# Anthropic's marketplaces
Source: https://code.claude.com/docs/en/plugins/anthropic-marketplaces

Get Anthropic's official plugin marketplace for Claude Code, browse its plugins, and move off the deprecated marketplaces.

Anthropic's official plugin marketplace for Claude Code is a catalog of plugins in the [`anthropics/claude-plugins-official`](https://github.com/anthropics/claude-plugins-official) GitHub repository. When you install a plugin from it in a Claude Code session, you type the marketplace's name after `@`, as in `/plugin install commit-commands@claude-plugins-official`.

> [!NOTE]
>
> These cases are covered on other pages:
>
> * **How to install a plugin**: see [Install plugins](/docs/en/plugins/install)
> * **A failed install**: see [Troubleshoot plugins](/docs/en/plugins/troubleshooting)

Go to the part of the page you need:

* To keep using a plugin from the community marketplace, see [Deprecated `claude-community` marketplace](#add-the-community-marketplace).
* To find a plugin in the official marketplace, see [Find plugins in the official marketplace](#find-plugins-in-the-official-marketplace).

## Anthropic's marketplaces

A marketplace is a catalog of plugins that a repository defines in its `.claude-plugin/marketplace.json` file. Besides the official `claude-plugins-official` marketplace, Anthropic publishes topic-specific marketplaces, such as `anthropics/skills` and `anthropics/knowledge-work-plugins`, which you add in a Claude Code session with `/plugin marketplace add <owner>/<repo>`.

Claude Code adds the official marketplace the first time you start an interactive terminal session, unless a [managed policy](/docs/en/plugins/org#allow-the-official-marketplace-and-your-own) or the `CLAUDE_CODE_DISABLE_OFFICIAL_MARKETPLACE_AUTOINSTALL` variable blocks it. If the official marketplace is missing, see [Marketplace `claude-plugins-official` not found](/docs/en/plugins/troubleshooting#marketplace-claude-plugins-official-not-found).

### Deprecated `claude-community` marketplace

The community marketplace, `claude-community` in [`anthropics/claude-plugins-community`](https://github.com/anthropics/claude-plugins-community), is deprecated, and plugins you installed from it may stop loading.

If you [sign in to Claude Code with a claude.ai account](/docs/en/plugins/loading#sign-in-requirements-for-terminal-sync), switch to the plugin's copy on claude.ai to keep using it:

1. Add the plugin to your account at [claude.ai/plugins](https://claude.ai/plugins), then start Claude Code again, which [downloads it in the background](/docs/en/plugins/loading#sync-timing-in-terminal-sessions).
2. To confirm the download, run `claude plugin list` in your shell and look for `<plugin>@synced` under `Synced from claude.ai`. It can show as not loaded until you disable the community copy.
3. In your shell, run `claude plugin disable <plugin>@claude-community` so that your next session [loads the claude.ai copy](/docs/en/plugins/loading#name-conflicts). For a plugin installed at project scope, run it in the project with `--scope local` to disable it for you alone.

If you sign in another way, or the plugin isn't on claude.ai or doesn't sync, look for it in the [official marketplace](#find-plugins-in-the-official-marketplace) or [its author's marketplace](#third-party-marketplaces). After you install it, disable the community copy with the command in step 3.

### Deprecated `claude-code-plugins` marketplace

> [!WARNING]
>
> The `claude-code-plugins` marketplace in `anthropics/claude-code` is deprecated. To add a plugin, run `claude plugin install <plugin>@claude-plugins-official` in your shell, and skip any tutorial step that runs `/plugin marketplace add anthropics/claude-code`.

Unless you have one of the two plugins below, you can leave your `claude-code-plugins` plugins and the marketplace as they are. They update from the `claude-plugins-official` repository.

* **`ralph-wiggum`**: this plugin is now `ralph-loop`, and its commands start with `/ralph-loop:`. If those commands aren't available, run `claude plugin install ralph-loop@claude-plugins-official` in your shell.
* **`claude-opus-4-5-migration`**: this plugin is retired, so remove it by running `claude plugin uninstall claude-opus-4-5-migration@claude-code-plugins` in your shell.

If any other plugin stopped working, see [Plugin installed but not working](/docs/en/plugins/troubleshooting#plugin-installed-but-not-working).

## Find plugins in the official marketplace

By default, Claude Code adds the official marketplace, `claude-plugins-official`, for you. Most of what it lists comes from partners and other authors rather than from Anthropic: tool vendors publish plugins that connect Claude Code to their services, and Anthropic maintains a smaller set of its own, such as `commit-commands`, `code-review`, `feature-dev`, and the [language server plugins](/docs/en/plugins/code-intelligence). The catalog changes often, so this page doesn't list it.

To see what's in it, use the **Discover** tab of `/plugin` in a Claude Code session, which you can search, or browse [Claude Marketplace](https://claude.com/marketplace/plugins) on the web.

## Browse and install from Anthropic's marketplaces

You can search Anthropic's marketplaces for a plugin in Claude Code, on the web, or on GitHub:

* **In Claude Code, by browsing**: run `/plugin` in an interactive session. Its **Discover** tab lists the plugins from your marketplaces.
* **In Claude Code, by name**: run `/plugin install <name>` in a session, which looks the name up in your marketplaces. If the plugin is in one of them, [its details open](/docs/en/plugins/install#install-a-plugin) in the `/plugin` panel. If it isn't, you see `Plugin "<name>" not found in any marketplace`.
* **On the web**: search the full catalog on [Claude Marketplace](https://claude.com/marketplace/plugins), which shows install counts and marks some plugins **Anthropic verified**.
* **On GitHub**: open `.claude-plugin/marketplace.json` in the marketplace's repository, such as [`anthropics/claude-plugins-official`](https://github.com/anthropics/claude-plugins-official). That file is the catalog itself.

Anthropic's directory is separate from these marketplaces. The directory is the catalog on claude.ai. A plugin you add from the directory on claude.ai reaches Claude Code through [account sync](/docs/en/plugins/loading#synced-plugins). To list your own plugin there, see [Submit to Anthropic's directory](/docs/en/plugins/publish#submit-to-anthropics-directory).

To install from the desktop app or from a script, or to see what a cloud session loads, see [Install plugins](/docs/en/plugins/install).

## Third-party marketplaces

Many popular plugins aren't in any Anthropic marketplace. They're in their authors' own marketplaces, usually a GitHub repository with a `.claude-plugin/marketplace.json` at its root.

Anthropic doesn't review third-party marketplaces, so read [Plugin security and trust](/docs/en/plugins/security) before you add one.

To use a third-party marketplace, add its repository in a Claude Code session with `/plugin marketplace add <owner>/<repo>`, then install with `/plugin install <plugin>@<marketplace-name>`. The marketplace name is the `name` field of that `marketplace.json`, and Claude Code prints it once it has added the marketplace.

For other ways to add a marketplace, see [Add a marketplace](/docs/en/plugins/install#add-a-marketplace).

## Next steps

* [Install and manage plugins](/docs/en/plugins/install): install a plugin from one of these marketplaces and choose a scope
* [Plugin security and trust](/docs/en/plugins/security): what a plugin can do on your machine and how to review one before you install it
* [Code intelligence plugins](/docs/en/plugins/code-intelligence): install one of the official marketplace's language-server plugins
* [Create a marketplace](/docs/en/plugins/create-marketplace): run your own marketplace alongside Anthropic's