# Recommend your plugin from your CLI
Source: https://code.claude.com/docs/en/plugins/cli-hints

Prompt Claude Code users to install your official-marketplace plugin by emitting a claude-code-hint tag from your CLI or SDK.

If you maintain a CLI or SDK, your tool can prompt Claude Code users to install your plugin. When your CLI detects that it's running inside Claude Code, have it write a one-line `<claude-code-hint />` tag to stderr. Claude Code removes the line from Bash and PowerShell tool output before the model sees the output, then shows the user a one-time install prompt.

This page applies only if your plugin is listed in `claude-plugins-official` or another marketplace with one of Anthropic's [official marketplace names](/docs/en/plugins/security#official-marketplace-names). The community marketplace, `claude-community`, isn't one of them.

> [!NOTE]
>
> To publish a plugin, see [Publish and distribute a plugin](/docs/en/plugins/publish).

## Emit the hint

Emit the tag only when `CLAUDECODE` or `CLAUDE_CODE_CHILD_SESSION` is set, so it doesn't appear when a person runs your CLI directly.

Claude Code sets `CLAUDECODE=1` in the commands it runs through the Bash and PowerShell tools and in hook commands. On v2.1.172 and later it also sets `CLAUDE_CODE_CHILD_SESSION=1` there. The variables differ in which processes carry them:

* **`CLAUDECODE`**: set by every Claude Code version. IDE extensions also set it in their integrated terminals, so a gate on `CLAUDECODE` alone also emits the tag when a person runs your CLI themselves in one of those terminals
* **`CLAUDE_CODE_CHILD_SESSION`**: set only in subprocesses Claude Code itself starts. Use it when you can require v2.1.172 or later

The [environment variables reference](/docs/en/env-vars) has the details.

The following examples gate on `CLAUDECODE` for the widest reach and emit a hint for a plugin named `example-cli` in the official marketplace:

```javascript Node.js theme={null}
if (process.env.CLAUDECODE) {
  process.stderr.write(
    '<claude-code-hint v="1" type="plugin" value="example-cli@claude-plugins-official" />\n',
  )
}
```

```python Python theme={null}
import os, sys

if os.environ.get("CLAUDECODE"):
    print(
        '<claude-code-hint v="1" type="plugin" value="example-cli@claude-plugins-official" />',
        file=sys.stderr,
    )
```

```go Go theme={null}
if os.Getenv("CLAUDECODE") != "" {
    fmt.Fprintln(os.Stderr,
        `<claude-code-hint v="1" type="plugin" value="example-cli@claude-plugins-official" />`)
}
```

```shell Shell theme={null}
if [ -n "$CLAUDECODE" ]; then
  printf '%s\n' '<claude-code-hint v="1" type="plugin" value="example-cli@claude-plugins-official" />' >&2
fi
```

Replace `example-cli` with your plugin's name in the official marketplace.

You can emit the hint on every invocation, because Claude Code prompts for each plugin once.

To check the emitter, run `CLAUDECODE=1 example-cli` in a terminal and confirm the tag line appears on stderr, then run `example-cli` without the variable and confirm nothing extra prints.

## Hint format

The tag must occupy its own line; Claude Code ignores a tag embedded mid-line.

The tag takes three attributes, all required:

| Attribute | Description |
| :- | :- |
| `v` | Protocol version. `1` is the only supported value |
| `type` | Hint kind. `plugin` is the only supported value |
| `value` | Plugin identifier in `name@marketplace` form |

Values may be double-quoted or unquoted; an unquoted value can't contain whitespace.

Claude Code removes the line from the output even when `v` or `type` is unrecognized.

## Check when the prompt appears

The prompt appears only in interactive terminal sessions. In `claude -p` runs, in subagent runs, and in hook command output, the tag is stripped and no prompt is shown. All of these checks must also pass:

* **Official and installable**: `value` names a plugin that Claude Code finds in its local copy of an official marketplace, that isn't already installed, and that no policy blocks
* **Analytics on**: a session where Claude Code's analytics are off never prompts, for example one with `DISABLE_TELEMETRY`, `DO_NOT_TRACK`, or `CLAUDE_CODE_DISABLE_NONESSENTIAL_TRAFFIC` set, or one on a third-party provider such as Amazon Bedrock, where the [automatic telemetry opt-out](/docs/en/data-usage#default-behaviors-by-api-provider) applies
* **Frequency limits**: one prompt per session, one prompt ever per plugin regardless of the user's answer, and none once 100 plugins have been prompted for on that machine
* **Not turned off**: the user hasn't chosen **No, and don't show plugin installation hints again**
* **Local, attended session**: the session's workspace is local rather than on a cloud or remote machine, and the session isn't running unattended. For example, a session started with `--cloud`, one serving Remote Control, or an agent-team teammate never prompts

## Preview what the user sees

When the checks in [Check when the prompt appears](#check-when-the-prompt-appears) pass, Claude Code shows a **Plugin recommendation** dialog like the following:

```text theme={null}
─────────────────────────────────────────────────────────────
  Plugin recommendation

    The example-cli command suggests installing a plugin.

    Plugin: example-cli
    Marketplace: claude-plugins-official
    Description: Official integration for example-cli deployments

    Would you like to install it?
    ❯ 1. Yes, install
      2. No
      3. No, and don't show plugin installation hints again

─────────────────────────────────────────────────────────────
```

The dialog names the first word of the shell command Claude ran, so users can spot a mismatch. Each answer has one effect:

* **Yes, install**: installs the plugin at [user scope](/docs/en/plugins/install#choose-an-install-scope)
* **No, and don't show plugin installation hints again**: turns off future hint prompts for that user
* **No answer for 30 seconds**: counts as **No**

## Next steps

* [Publish and distribute a plugin](/docs/en/plugins/publish): share a plugin through your own marketplace or Anthropic's directory
* [Plugin commands reference](/docs/en/plugins/cli-reference#plugin-install): the shell command that installs the same plugin outside a session