# Plugin commands reference
Source: https://code.claude.com/docs/en/plugins/cli-reference

Reference for the claude plugin shell commands, /plugin and /reload-plugins in a session, and the flags that load a plugin for one session.

You run plugin commands either as `claude plugin` from your shell or a script, or as `/plugin` and `/reload-plugins` inside a Claude Code session. This reference gives each command's flags, defaults, output, and exit codes, along with the two flags that load a plugin for one session.

The tables below list each subcommand's commonly used options, not every option. Run `claude plugin --help` in your shell to see which subcommands your version has, and `claude plugin <subcommand> --help` for a subcommand's full option list.

> [!NOTE]
>
> These cases are covered on other pages:
>
> * **Install and manage steps, and where `/plugin` runs**: see [Install and manage plugins](/docs/en/plugins/install)
> * **What a command changes on disk and which scope takes precedence**: see [Plugin loading reference](/docs/en/plugins/loading)
> * **What an error message means**: see [Troubleshoot plugins](/docs/en/plugins/troubleshooting)

## claude plugin commands

Run `claude plugin <subcommand>` from your shell or a script, outside a Claude Code session. These subcommands install and manage plugins without opening the [`/plugin`](#plugin-in-a-session) panel.

`claude plugins` is an alias for `claude plugin`.

Every subcommand shares these exit codes, plugin arguments, and scope values:

* **Exit codes**: `0` on success and `1` on failure. `validate` adds exit `2` for an unexpected error, and `eval` adds the codes listed in [its section](#plugin-eval).
* **Plugin arguments**: a `<plugin>` argument is a plugin `name` or `name@marketplace`. When two marketplaces offer the same name, use the qualified form. `configure` and `restore-set-aside` take only the qualified form.
* **Scopes**: `--scope` takes `user`, `project`, or `local`, and names the settings file the command writes to. `update` also takes `managed`.

In a terminal, success lines leave out `Successfully`, as in `Installed plugin:`. When stdout or stderr isn't a terminal, `Successfully` stays.

### plugin init

Scaffold a new plugin at `~/.claude/skills/<name>/`. Unless your administrator has [blocked skills-directory plugins](/docs/en/plugins/loading#skills-directory-plugins-blocked-by-managed-settings), it loads in your next session as `<name>@skills-dir`.

`new` is an alias for `init`.

For the create, test, and edit workflow that begins with this command, see [Create a plugin](/docs/en/plugins/create).

```bash theme={null}
claude plugin init <name> [options]
```

`<name>` becomes the directory name under `~/.claude/skills/` and the plugin's `name` in its manifest.

The command has no flag for another location. To scaffold inside a project instead, see [Create a plugin](/docs/en/plugins/create).

| Flag | Description |
| :- | :- |
| `--description <text>` | Manifest description |
| `--author <name>` | Author name. Defaults to `git config user.name` |
| `--author-email <email>` | Author email. Defaults to `git config user.email` |
| `--with <components...>` | Also scaffold starter files for `skills`, `agents`, `hooks`, `mcp`, `lsp`, `output-style`, or `channel` |
| `-f, --force` | Overwrite an existing `.claude-plugin/` at the target |

Scaffold a plugin with starter skill and hook files:

```bash theme={null}
claude plugin init my-helper --with skills hooks
```

Claude Code validates what it wrote and prints `Created plugin "my-helper" at ~/.claude/skills/my-helper`, followed by the id it loads as and the `claude plugin disable` command that turns it off.

Claude Code exits `1` without writing when it can't scaffold safely, and the message names the reason. These are common reasons:

* An unknown `--with` value
* An existing scaffold at the target without `--force`
* A managed marketplace allowlist without the `skills-dir` source, or a blocklist that names it. The message is [`Plugins from ~/.claude/skills/ are blocked by your organization's managed settings`](/docs/en/plugins/troubleshooting#plugins-from-claude-skills-are-blocked-by-your-organizations-managed-s).

### plugin install

Install a plugin from one of your marketplaces. `i` is an alias for `install`.

```bash theme={null}
claude plugin install <plugin> [options]
```

Most plugins install without a prompt. For a plugin whose marketplace entry [runs a command to install it](/docs/en/plugins/host-marketplace) or [sets a `headersHelper` for its download](/docs/en/plugins/host-marketplace#how-users-accept-a-headershelper-command), Claude Code first prints the command and asks `Run this command now? [y/N]`.

| Flag | Description |
| :- | :- |
| `-s, --scope <scope>` | Installation scope: `user`, `project`, or `local`. Defaults to `user` |
| `--config <key=value>` | Set a [`userConfig`](/docs/en/plugins/manifest-reference#user-configuration) option the plugin's manifest declares. Repeat the flag for each option. A key written `<server>.<key>` sets a setting that a [bundled MCP server](/docs/en/plugins/components#include-a-packaged-mcpb-server) declares in its own `user_config` instead, for a bundle file shipped inside the plugin. The `<server>.<key>` form requires Claude Code v2.1.285 or later |
| `-y, --yes` | Accept the displayed install command without the `Run this command now?` prompt. Ignored when the command runs inside a Claude Code session, such as from the Bash tool or a hook |
| `--accept-command <sha256>` | Accept the displayed install command whose `sha256` a previous [`--json` run](#plugin-json-result) reported in `shownCommand`, in place of `-y`. Can't be combined with `-y`. See [Accept a displayed install command](#accept-a-displayed-install-command). Requires Claude Code v2.1.271 or later |
| `--json` | Print the result as one JSON object on the last line of stdout instead of the human-readable message, for use in scripts. See [JSON result format](#plugin-json-result) |
| `--marketplace <source>` | Install `<plugin>`, given by its bare name, from the marketplace at `<source>`, adding the marketplace first if you haven't added it yet. See [Add a marketplace and install in one command](/docs/en/plugins/install#add-a-marketplace-and-install-in-one-command). Requires Claude Code v2.1.292 or later |

Run `claude plugin install --help` in your shell to see every option your version supports.

Pass `-y` from your own terminal to accept the displayed command without the prompt. Here's what happens without a TTY and when Claude runs the command:

* **stdin or stdout isn't a TTY, and you pass neither `-y` nor `--accept-command`**: the install is refused. The output says the command was only displayed, and the exit code is `1`
* **Claude runs the command through its Bash tool**: `-y` is ignored. Run the command from your own terminal instead

To share a plugin with everyone who clones the project, run `claude plugin install` with `--scope project` and commit `.claude/settings.json`. Then have each person [add the marketplace](/docs/en/plugins/install#add-a-marketplace) and [run the same command](/docs/en/plugins/loading#enabled-in-project-settings-but-not-installed) in their own clone:

```bash theme={null}
claude plugin install formatter@my-marketplace --scope project
```

Claude Code prints `Successfully installed plugin: formatter@my-marketplace (scope: project)`. When nothing new is installed, the output says why:

* **Already installed at that scope**: the output is `Plugin "formatter@my-marketplace" is already installed (scope: project)` and the exit code is `0`
* **You decline a command-source prompt**: the output is `Aborted.` and the exit code is `1`
* **You decline a `headersHelper` prompt, or it can't be confirmed without a TTY**: the output is `Aborted — the command was not run.` and the exit code is `1`

#### JSON result format

When you pass `--json` to `plugin install`, the last line of stdout is one JSON object. Parse only that line, because Claude Code prints any command the marketplace declares ahead of it.

Three fields are always present:

* `command`: the subcommand that ran, such as `install`
* `outcome`: `ok` or `failed`
* `message`: a human-readable description of the result

Other fields, such as `pluginId`, `scope`, and `failureCode`, appear only when they apply.

Two fields report how a [`command` source](/docs/en/plugins/marketplace-reference#command-plugin-source) ran. Both require Claude Code v2.1.330 or later:

* `commandPrinted`: `true` when the install succeeded and the source's command wrote to stderr
* `commandFailed`: `true` when the source's command exited with an error, was killed by a signal, or timed out

The `--json` option on `plugin uninstall`, `plugin update`, `plugin enable`, and `plugin disable` prints the same object with that subcommand's own fields.

A usage error, such as an invalid `--scope`, prints no result line and exits `1` with the reason on stderr.

#### JSON result for marketplace commands

On `plugin marketplace add`, `plugin marketplace remove`, and `plugin marketplace update`, `--json` prints one JSON object on the last line of stdout with `command`, `outcome`, and `message` fields. The following is the result of `claude plugin marketplace remove your-marketplace --json`:

```json theme={null}
{"command":"marketplace-remove","outcome":"ok","marketplace":"your-marketplace","message":"Successfully removed marketplace: your-marketplace"}
```

The `command` value is `marketplace-add`, `marketplace-remove`, or `marketplace-update`. The fields below appear only when they apply:

* `marketplace`: the name of the marketplace the command acted on
* `failureCode`: a code for why the command failed, such as `invalid_source`

`plugin marketplace add` and `plugin marketplace remove` can print no result line when the argument is the [reserved name](/docs/en/plugins/marketplace-reference#reserved-names) `anthropic-plugin-directory`, so check the exit code for that name.

#### Accept a displayed install command

When a `--json` run displays a marketplace-declared command and doesn't run it, the `failed` result also carries a `shownCommand` object. Its fields include the command as displayed, the plugin it belongs to, and the command's `sha256`.

To accept exactly that command, re-run with that `sha256` as `--accept-command` from your own terminal, because the flag has no effect inside a Claude Code session. Requires Claude Code v2.1.271 or later.

The `sha256` counts as acceptance for exactly that command, plugin, and marketplace catalog. If any of them changed since the command was displayed, Claude Code doesn't accept the `sha256` and shows the command again. A change that the run's own marketplace refresh fetches also counts as such a change.

If `shownCommand.acceptCommandMatched` is `false`, the `sha256` you passed doesn't match the command now displayed. Review that command before re-running with its `sha256`.

### plugin uninstall

Remove an installed plugin from one scope. `remove` and `rm` are aliases for `uninstall`.

```bash theme={null}
claude plugin uninstall <plugin> [options]
```

| Flag | Description |
| :- | :- |
| `-s, --scope <scope>` | Uninstall from scope: `user`, `project`, or `local`. Defaults to `user` |
| `--keep-data` | Preserve the plugin's persistent data directory, `~/.claude/plugins/data/<id>/` |
| `--prune` | Also remove auto-installed [dependencies](/docs/en/plugins/dependencies) that no remaining plugin needs |
| `-y, --yes` | Skip the `--prune` confirmation prompt. Required with `--prune` when stdin or stdout isn't a TTY |
| `--json` | Print the result as one JSON object on the last line of stdout, in the [same format as `plugin install --json`](#plugin-json-result). Can't be combined with `--prune` |

Uninstall a plugin from project scope:

```bash theme={null}
claude plugin uninstall formatter@my-marketplace --scope project
```

Claude Code prints `Successfully uninstalled plugin: formatter (scope: project)`. When the plugin isn't installed at that scope, the command prints a line that starts `Failed to uninstall plugin "formatter@my-marketplace":` and exits `1`.

If the failure line continues with `"formatter" was not uninstalled:` and names a settings file, Claude Code couldn't confirm that the scope's settings no longer switch the plugin on, so the plugin stays installed with everything it saved. With `--json`, the result carries `failureCode: "settings_still_on"`. This settings check requires Claude Code v2.1.282 or later.

#### What an uninstall deletes and keeps

If you uninstall a plugin that's still installed at another [scope](/docs/en/plugins/install#choose-an-install-scope) or in another project, Claude Code keeps the plugin's stored [options and secrets](/docs/en/plugins/manifest-reference#user-configuration) and data directory, `~/.claude/plugins/data/<id>/`. With `--json`, you see `keptData: false` both when Claude Code deletes the directory and when another installation is the only reason it remains.

When you uninstall the plugin's only remaining installation, Claude Code deletes the options, secrets, and data directory. Some or all of them can still remain, for example:

* If you pass `--keep-data`, or select the **Yes, uninstall and keep its data** option when `/plugin` asks about the data, the data directory remains
* When another installed plugin uses the same folder, such as one whose ID differs from this one only in letter case, the data directory remains
* When Claude Code can't read the list of installed plugins back after it removes the plugin from that scope, the options, secrets, and data directory all stay, because the plugin may still be installed at another scope. The uninstall still succeeds. The message lists what stayed and how to delete it, and with `--json` the result carries `savedKept: "install_records_unreadable"`

In these cases, you see `keptData: true` with `--json`, or `· data preserved` if `/plugin` asked about the data. Unless you chose to keep the data, `keptData: true` and `· data preserved` require Claude Code v2.1.281 or later. The `savedKept` field requires Claude Code v2.1.282 or later.

When Claude Code deletes the options and secrets, it also deletes the files that v2.1.326 or later extracted into `~/.claude/plugins/mcpb/` from the plugin's [MCP bundles](/docs/en/plugins/components#include-a-packaged-mcpb-server). It keeps them while another plugin uses an identical bundle. Any extracted files you still find there are [cleaned up automatically](/docs/en/claude-directory#cleaned-up-automatically) once no session has used them for the `cleanupPeriodDays` period. For the plugin's MCP sign-ins, see [Remove a plugin you no longer trust](/docs/en/plugins/security#remove-a-plugin-you-no-longer-trust).

### plugin enable

Enable a disabled plugin. For a [plugin synced from claude.ai](/docs/en/plugins/loading#synced-plugins), pass `<name>@synced` as the plugin.

```bash theme={null}
claude plugin enable <plugin> [options]
```

| Flag | Description |
| :- | :- |
| `-s, --scope <scope>` | Scope to enable at: `user`, `project`, or `local`. Auto-detected when omitted |
| `--json` | Print the result as one JSON object on the last line of stdout, in the [same format as `plugin install --json`](#plugin-json-result) |

Without `--scope`, the command checks your settings files in the order local, project, user, and uses the first scope that mentions the plugin.

If you pass a `--scope` where the plugin isn't declared, the command either writes an override or fails:

* **A scope that [takes precedence](/docs/en/plugins/loading#find-where-a-plugin-is-enabled) over the declaring one**: Claude Code writes an override at the scope you passed. For example, `claude plugin disable formatter --scope local` turns off a project-enabled plugin for you alone
* **Any other scope**: the command fails with `Plugin "formatter" is installed at project scope, not user. Use --scope project or omit --scope to auto-detect.`

If the plugin is already enabled at the resolved scope, the command prints `Plugin "formatter" is already enabled` and exits `1`. With `--json`, the result has `"failureCode": "already_in_goal_state"` and `"alreadyInGoalState": true`, so a script can treat that case as success.

When the plugin declares [dependencies](/docs/en/plugins/dependencies), Claude Code enables them too. The command fails in these cases:

* **A dependency is not installed**: enable fails and prints the `claude plugin install` command for each missing dependency
* **A dependency is blocked by your organization's plugin policy**: enable fails and names the blocked dependency
* **A dependency is set to `false` at a scope with higher precedence than the target scope**: enable fails. Enable the dependency at that scope, or pass `--scope` to write there

Re-enable a plugin wherever it's declared:

```bash theme={null}
claude plugin enable formatter
```

Claude Code prints `Successfully enabled plugin: formatter (scope: project)`, naming the scope it detected.

### plugin disable

Disable a plugin without uninstalling it. For a [plugin synced from claude.ai](/docs/en/plugins/loading#synced-plugins), pass `<name>@synced` as the plugin.

```bash theme={null}
claude plugin disable [plugin] [options]
```

| Flag | Description |
| :- | :- |
| `-a, --all` | Disable installed and synced plugins, except any that your organization requires and their dependencies. Can't be combined with a plugin name or `--scope` |
| `-s, --scope <scope>` | Scope to disable at: `user`, `project`, or `local`. Auto-detected when omitted |
| `--json` | Print the result as one JSON object on the last line of stdout, in the [same format as `plugin install --json`](#plugin-json-result) |

Without `--scope`, the scope is auto-detected in the same local, project, user order as [`plugin enable`](#plugin-enable).

If you pass neither a plugin name nor `--all`, Claude Code prints `Please specify a plugin name or use --all to disable all plugins` and exits `1`. Disabling a plugin that is already disabled prints `Plugin "formatter" is already disabled` and exits `1`, as [`plugin enable`](#plugin-enable) does for an already-enabled plugin.

The command fails for a plugin that is still required:

* **Another enabled plugin [depends on](/docs/en/plugins/dependencies) it**: the command fails and names the dependents to disable first
* **Your organization requires it as a synced plugin**: the command fails and saves nothing

Disable one plugin:

```bash theme={null}
claude plugin disable formatter
```

Claude Code prints `Successfully disabled plugin: formatter (scope: project)`.

### plugin update

Update a plugin to the latest version its marketplace offers. The new version loads in your next session, or after you run `/reload-plugins` in a running one.

```bash theme={null}
claude plugin update <plugin> [options]
```

| Flag | Description |
| :- | :- |
| `-s, --scope <scope>` | Scope to update: `user`, `project`, `local`, or `managed`. Auto-detected when omitted |
| `-y, --yes` | Accept a changed install command from a [command-source](/docs/en/plugins/host-marketplace) plugin, without the prompt. Required when stdin or stdout isn't a TTY, unless you pass `--accept-command` |
| `--accept-command <sha256>` | Accept the marketplace-declared command whose `sha256` a previous [`--json` run](#plugin-json-result) reported in `shownCommand`, in place of `-y`. Can't be combined with `-y`. Requires Claude Code v2.1.271 or later |
| `--json` | Print the result as one JSON object on the last line of stdout, in the [same format as `plugin install --json`](#plugin-json-result) |

Update a plugin:

```bash theme={null}
claude plugin update formatter@my-marketplace
```

Claude Code prints `Checking for updates for plugin "formatter@my-marketplace"…`, then the result. When nothing is newer, it prints `formatter is already at the latest version (1.0.0).` and exits `0`, unless it [retries the plugin's dependency install](#retry-an-unfinished-dependency-install) and that install fails.

#### Which scope the command updates

If you omit `--scope`, the command updates the plugin at the most specific scope it's installed at for your current project, checking local, project, user, then managed.

Before v2.1.281, the command used `user` when you omitted `--scope`, so updating a plugin installed only at project or local scope failed with `Plugin "<name>" is not installed at scope user`. On those versions, pass `--scope`.

`managed` is the one scope you can update but not install to. For admin-installed plugins, see [Manage plugins for your organization](/docs/en/plugins/org).

#### Update by bare name

You can pass a bare plugin name, which the command matches against your installed plugins. When installed plugins from different marketplaces share the name, the command refuses the update and lists the qualified `plugin-name@marketplace-name` commands to run instead.

#### Retry an unfinished dependency install

When the plugin is already at its latest version, the command can also retry an unfinished dependency install in its cached copy. For the cases where that retry runs or is skipped, see [The packages it lists are not installed](/docs/en/plugins/troubleshooting#the-packages-it-lists-are-not-installed). If the retry fails, the output is `Failed to update plugin "formatter@my-marketplace"` with the reason and the exit code is `1`. Before v2.1.287, the command reported the plugin at its latest version without retrying the install.

### plugin list

List installed plugins with their version, scope, and status.

```bash theme={null}
claude plugin list [options]
```

| Flag | Description |
| :- | :- |
| `--json` | Print the list as JSON |
| `--available` | Also list marketplace plugins that aren't installed, or are installed only for other projects. Has no effect without `--json` |
| `--data-size [plugin]` | Measure each installed plugin's [saved data directory](#what-an-uninstall-deletes-and-keeps), or only the named plugin's, given as `name@marketplace`. Has no effect without `--json`. If the name has no install record, the command prints `--data-size names a plugin that is not installed` and exits `1` instead of printing the list |

Claude Code groups the human-readable output by how each plugin loads:

* **`Installed plugins:`**: plugins you installed from a marketplace
* **`Session-only plugins (--plugin-dir / --plugin-url):`**: plugins loaded by those flags in the same command, as in `claude --plugin-dir ./my-plugin plugin list`
* **`Skills-directory plugins (.claude/skills/*):`**: plugins Claude Code found in a skills directory
* **`Synced from claude.ai`**: [plugins synced from your claude.ai account](/docs/en/plugins/loading#synced-plugins)
* **`Built-in plugins:`**: [plugins built into Claude Code](/docs/en/plugins/mods/overview#mods-built-into-claude-code). Requires Claude Code v2.1.332 or later

#### JSON output

With `--json`, Claude Code prints an array with one object per installation. Each object has the first four fields in this table. The other fields appear only when they apply.

| Field | Type | Description |
| :- | :- | :- |
| `id` | string | `name@marketplace` for installs, `name@inline` for session-only plugins, `name@skills-dir` for skills-directory plugins, `name@synced` for plugins synced from claude.ai, `name@builtin` for built-in plugins |
| `version` | string | For a marketplace install, the [version Claude Code computed](/docs/en/plugins/loading#versions-and-updates) at install. For any other plugin, the manifest's `version`, or `unknown` when it declares none |
| `scope` | string | `user`, `project`, `local`, or `managed` for installs; `user` or `project` for skills-directory plugins; `session` for session-only plugins; `synced` for plugins synced from claude.ai; `user` or `managed` for built-in plugins |
| `enabled` | boolean | Whether the plugin is enabled in your merged settings |
| `installPath` | string | Directory the plugin loads from, except for a plugin that sessions [load in place](/docs/en/plugins/loading#in-place-and-copied-plugins) from its marketplace's folder. Absent for built-in plugins |
| `readFromFolder` | string | For a plugin that sessions [load in place](/docs/en/plugins/loading#in-place-and-copied-plugins) from its marketplace's folder, the plugin's source directory inside that folder. Requires Claude Code v2.1.289 or later |
| `folderVersion` | string | With `readFromFolder`, the plugin's `version` as Claude Code loaded it from that folder, which can differ from the `version` field above. Absent when the plugin didn't load or declares no version. Requires Claude Code v2.1.289 or later |
| `installedAt` | string | ISO timestamp of the install. Marketplace installs only |
| `lastUpdated` | string | ISO timestamp of the last update. Marketplace installs only |
| `projectPath` | string | Project the install belongs to. `project` and `local` scope only |
| `mcpServers` | object | The plugin's MCP server definitions, when a marketplace-installed plugin has any |
| `mcpServerNamespace` | string | The `<plugin-name>` part of each [`plugin:<plugin-name>:<server-name>` server name](/docs/en/mcp#plugin-provided-mcp-servers). Present with the `mcpServers` field. Requires Claude Code v2.1.335 or later |
| `errors` | array of strings | Load errors |
| `notes` | array of strings | Warnings that aren't load errors, such as authoring issues or [packages that aren't installed](/docs/en/plugins/loading#when-the-dependency-install-fails-or-is-skipped) |
| `errorDetails` | array of objects | One object per `errors` entry, giving its diagnostic `type` and the names it refers to, such as the plugin, marketplace, server, or file. From v2.1.349, the `cause` field on some objects names what went wrong, such as `not-enabled` or `not-cached` |
| `noteDetails` | array of objects | The same detail objects for each `notes` entry |
| `hasUserConfig` | boolean | Present and `true` when the plugin loaded and its manifest declares [`userConfig` options](/docs/en/plugins/manifest-reference#user-configuration). Absent for a plugin that failed to load, whatever its manifest declares. Requires Claude Code v2.1.285 or later |
| `requiredByOrganization` | boolean | Present and `true` for a synced plugin that [your organization requires](/docs/en/plugins/loading#control-which-synced-plugins-load). Requires Claude Code v2.1.335 or later |
| `projectEnabled` | boolean | Whether the project's shared `.claude/settings.json` turns the plugin on. Marketplace installs only. Requires Claude Code v2.1.285 or later |
| `dataDirSize` | object | With `--data-size`, the size of the plugin's [saved data directory](#what-an-uninstall-deletes-and-keeps) as `bytes` and `human`; absent when the directory is missing or empty. Marketplace installs only |
| `dataDirUnreadable` | boolean | With `--data-size`, `true` when the saved data directory exists but couldn't be measured. Marketplace installs only |

With `--json --available`, Claude Code prints one object instead of an array. The object's `installed` field contains the array of installed-plugin objects. The `available` field contains one object per marketplace plugin that isn't installed, or is installed only for other projects. Each object in `available` has the fields below.

| Field | Type | Description |
| :- | :- | :- |
| `pluginId` | string | `name@marketplace` |
| `name` | string | The plugin's name in the marketplace |
| `marketplaceName` | string | The marketplace that offers it |
| `source` | string or object | The marketplace entry's [source](/docs/en/plugins/marketplace-reference#plugin-sources): a string for a relative path, an object otherwise |
| `description` | string | The entry's description, when it has one |
| `version` | string | The entry's version, when it declares one |
| `installCount` | number | Install count, when Claude Code has one for the plugin |
| `onlyInOtherProjects` | boolean | Present and `true` when the plugin is installed only for other projects. Requires Claude Code v2.1.349 or later |
| `notInSettings` | boolean | Present whenever `onlyInOtherProjects` is present. The value is `true` when no settings that apply in this project turn the plugin on or off, otherwise `false`. Requires Claude Code v2.1.349 or later |

### plugin details

Show a plugin's component inventory and its projected token cost.

The plugin must be loaded: installed, found in a skills directory, or passed with `--plugin-dir` or `--plugin-url` in the same command. The `<name>` is a plugin `name` or `name@marketplace`.

```bash theme={null}
claude plugin details <name>
```

Show what an installed plugin contributes:

```bash theme={null}
claude plugin details formatter
```

Claude Code prints the plugin's name, version, description, and source, then these sections:

* **`Component inventory`**: the plugin's skills, agents, hooks, MCP servers, and LSP servers
* **`Permissions`**: tools that skills and commands pre-approve, shell commands they run, and hook commands. Requires Claude Code v2.1.349 or later and [feature-flag fetching](/docs/en/env-vars#features-that-need-feature-flag-fetching)
* **`Projected token cost`**: the always-on tokens the plugin adds to every session
* **`Per-component (rounded)`**: always-on and on-invoke estimates for each skill, agent, and command. Omitted when the plugin has none

For what the two cost figures mean, see [Measure plugin cost and usage](/docs/en/plugins/measure#measure-what-a-plugin-costs).

For a plugin that isn't loaded, Claude Code prints this message and exits `1`:

```text theme={null}
Plugin "formatter" not found. Run `claude plugin list` to see installed plugins, or pass --plugin-dir <path> to load one from disk.
```

An ID that ends in `@builtin` names one of the [plugins built into Claude Code](/docs/en/plugins/mods/overview#mods-built-into-claude-code). If you pass such an ID and Claude Code doesn't find that plugin, the message reads instead:

```text theme={null}
Plugin "<name>@builtin" not found. To see the built-in plugins, run `claude plugin list`, or /plugin in a session.
```

### plugin configure

Show an installed plugin's [`userConfig`](/docs/en/plugins/manifest-reference#user-configuration) options and which are set, or save values piped in on stdin. Requires Claude Code v2.1.285 or later.

```bash theme={null}
claude plugin configure <plugin>
```

| Flag | Description |
| :- | :- |
| `--values-stdin` | Read option values from stdin as a JSON object of single-line strings and save them. Options you leave out keep their saved values |
| `--json` | Print the result as one JSON object on stdout. Without `--values-stdin`, the object carries the options' `schema` and `choices`, their starting `inputs`, and the `configured` and `unconfigured` option names. With `--values-stdin`, it carries the `saved` option names and, when they could be read back, the `unconfigured` ones |

Without flags, the command lists each option with up to three labels: `required` or `optional`, then `sensitive` for an option the manifest declares sensitive, then `set` or `not set`. It prints no saved values. With `--json`, the output includes the saved values of options that aren't sensitive, and never the text of a sensitive one.

To save values, write them to a file as a JSON object that maps option keys to string values, then pass the file on stdin. Replace `formatter@my-marketplace` with your own plugin's id as `claude plugin list` shows it. This example sets one option named `api_url` from a file `values.json` that contains `{"api_url": "https://example.com"}`:

```bash theme={null}
claude plugin configure formatter@my-marketplace --values-stdin < values.json
```

Claude Code validates each value against the option's declared type and prints `Configuration saved. Restart Claude Code to apply it.` If you pass a key the manifest doesn't declare, or a value that fails validation, the command saves nothing, prints `Failed to save configuration:` with the reason, and exits `1`. With `--json`, a refused value also prints an object on stdout whose `refused` field carries the `message` and, when one option is at fault, its `option` key.

Pass the plugin's full `name@marketplace` id, as `claude plugin list` shows it. `configure` doesn't accept a bare `name`. When no loaded plugin has that id, the command prints `No installed plugin has the id "<plugin>".` and exits `1`.

For the settings of a bundled MCP server, see [`plugin install --config`](#plugin-install) or the **Configure** item in `/plugin`.

### plugin restore-set-aside

Restore or delete the [options and secrets](/docs/en/plugins/manifest-reference#user-configuration) that Claude Code set aside when your organization replaced a plugin marketplace with one of the same name. Requires Claude Code v2.1.321 or later.

Restore them to let any plugin installed under that `name@marketplace` id read them, including one from the replacement marketplace. Otherwise, leave them set aside, or pass `--discard` to delete them. If the id already holds a value for an option, restoring can keep that value and drop the set-aside one.

```bash theme={null}
claude plugin restore-set-aside <plugin>@<marketplace> [options]
```

| Flag | Description |
| :- | :- |
| `--discard` | Delete the set-aside options and secrets instead of restoring them |

Pass the plugin's full `name@marketplace` id, copied from the note that `claude plugin list` prints without `--json`. If `restore-set-aside` prints `No options or secrets are set aside for <plugin>.`, check that you passed the full id, because a bare `name` matches nothing.

### plugin prune

Remove auto-installed [dependencies](/docs/en/plugins/dependencies) that no installed plugin needs anymore. The command never removes a plugin you installed yourself. `autoremove` is an alias for `prune`.

```bash theme={null}
claude plugin prune [options]
```

| Flag | Description |
| :- | :- |
| `-s, --scope <scope>` | Prune at scope: `user`, `project`, or `local`. Defaults to `user` |
| `--dry-run` | List what would be removed without removing it |
| `-y, --yes` | Skip the confirmation prompt. Required when stdin or stdout isn't a TTY |

Preview what a prune would remove:

```bash theme={null}
claude plugin prune --dry-run
```

Claude Code lists the orphaned dependencies and ends with `(dry run — nothing removed)`. With none to remove, it prints a line that starts `Nothing to prune`.

Without `--dry-run`, the command removes the orphaned dependencies only after you confirm at the prompt or pass `-y`.

The exit code is `0` whatever you answer at the prompt.

What `prune` does depends on whether a terminal is attached and whether you pass `-y`:

| Terminal and flags | What happens |
| :- | :- |
| Interactive terminal, no `-y` | Lists the orphaned dependencies and asks `Remove? [y/N]` |
| Any terminal, `-y` | Removes them and prints `Removed N auto-installed plugins: <names>` |
| Non-TTY stdin or stdout, no `-y` | Prints the list and ``Not a TTY — run `claude plugin prune -y` to remove.``, removing nothing |

### plugin eval

Run a plugin's [eval cases](/docs/en/plugin-evals) and report scored results. Requires Claude Code v2.1.269 or later.

Claude Code runs each case several times in an isolated session with the target plugin loaded, and by default also without the plugin so the report shows the difference. See [Test plugins with evals](/docs/en/plugin-evals) for the case format, graders, results, and CI usage.

```bash theme={null}
claude plugin eval [target] [options]
```

The optional `target` defaults to the current directory and takes any of these forms:

* A plugin directory
* A single `prompt.md` or `case.yaml` file
* An installed plugin as `name` or `name@marketplace`
* `name@skills-dir`
* `name@inline`, for a plugin folder that you [load with `--plugin-dir`](/docs/en/plugin-evals#choose-what-to-evaluate). Requires Claude Code v2.1.349 or later.

Put the target before `--tag`, `--allow-tools`, [`--disallow-tools`](/docs/en/plugin-evals#disallow-tools), and `--json`. A target written after one of them can be read as a tag, a tool name, or the JSON output path.

This table lists the options most runs use. Run `claude plugin eval --help` for the complete set, including `--case`, `--tag`, `--output-dir`, `--report`, `--allow-real-servers`, `--keep-temp`, and `--verbose`.

| Option | Description | Default |
| :- | :- | :- |
| `--runs <n>` | Runs per case in each [arm](/docs/en/plugin-evals#compare-against-a-no-plugin-baseline) | Each case's `runs`, else 3 |
| `-j, --concurrency <n>` | Agent sessions to run at once, 1 to 8. They share your rate limit | `1` |
| `--model <model>` | Model for the agent under test | Each case's `model`, else `ANTHROPIC_MODEL` if set, else Claude Code's default |
| `--judge-model <model>` | Model for `llm` and `baseline` graders | The model for [background tasks](/docs/en/plugin-evals#grade-the-result) |
| `--ablation <mode>` | `none` or `with-without`. See [Score against the no-plugin baseline](/docs/en/plugin-evals#compare-against-a-no-plugin-baseline) | Decided per case, as that section describes |
| `--threshold <0..1>` | Exit 1 if any case scores below this | `1.0` |
| `--max-cost-usd <usd>` | Stop before the next run once spend reaches this, exit 2, and report partial results | No limit |
| `--allow-tools <tools...>` | Grant tools beyond the read-only set, such as `Bash`, `Write`, `Edit`, or `"mcp__plugin_<plugin>_<server>__*"`. See [Grant tools](/docs/en/plugin-evals#grant-tools) | |
| `--scaffold` | Run each case's [`scaffold_script`](/docs/en/plugin-evals#add-setup-or-history-with-case-yaml) | Off |
| `--trust-plugin` | Skip the first-run trust prompt, for CI. See [What a run can access](/docs/en/plugin-evals#security) | Off |
| `--mocks <mode>` | `record` or `off`. See [Mock MCP servers](/docs/en/plugin-evals#mock-mcp-servers) | `record` |
| `--eval-dir <dir>` | Directory below the plugin that holds the cases | The manifest's `experimental.evals`, else `evals` |
| `--json [path]` | Print the [result document](/docs/en/plugin-evals#json-result) to stdout, or write it to a `.json` path | |
| `--no-publish` | Keep the HTML report local | |

The exit code reports how the run ended. To act on it in a pipeline, see [Run evals in CI](/docs/en/plugin-evals#run-evals-in-ci).

| Exit code | Meaning |
| :- | :- |
| `0` | The suite passed: every case meets the threshold and nothing else failed the run |
| `1` | A failing case, a load error, an untrusted plugin directory, a run that [ended on an API error](/docs/en/plugin-evals#runs-ended-on-an-api-error), or another failure |
| `2` | A partial run |
| `130` | Interrupted |
| `143` | Terminated |

### plugin eval init

Create an eval suite for the plugin in the current directory. Requires Claude Code v2.1.269 or later. See [Create your first eval suite](/docs/en/plugin-evals#create-your-first-eval-suite).

```bash theme={null}
claude plugin eval init [name] [options]
```

Run the command from the plugin's root folder, the directory that holds `.claude-plugin/plugin.json` or the skill's `SKILL.md`. To scaffold the suite in another directory on purpose, pass `--eval-dir`.

In a terminal, the command opens an interactive Claude Code session for an authoring interview. In the interview, Claude does the following:

1. Reads the plugin
2. Asks you what it should do well
3. Proposes cases and graders
4. Writes the case files
5. Runs the cases and reviews the grades with you to check that the graders score the way you would

With `--bare`, or without a terminal, the command writes a blank single-case template instead. When Claude runs the command from inside a Claude Code session, the command prints the interview instructions for that session to follow rather than writing a template.

The optional `name` is a case name. It's required with `--bare` or without a terminal, because the command writes the blank template for that case. A case name starts with a letter or digit and contains only letters, digits, `.`, `_`, and `-`. On every platform, the command also refuses names that Windows can't store, such as `con` or a name ending in `.`.

The command accepts these options:

| Option | Description | Default |
| :- | :- | :- |
| `--bare` | Write a blank `prompt.md` and `graders/criteria.md` for `<name>` instead of running the interview | |
| `-i, --interactive` | Require the interview. Fails without a terminal instead of writing a template | |
| `--eval-dir <dir>` | Directory below the current directory to write cases into | The manifest's `experimental.evals`, else `evals` |

### plugin tag

Create an annotated git tag named `<name>--v<version>` for a plugin release. Before tagging, the command checks that the plugin's `plugin.json` and any marketplace entry that lists it agree on the version.

For when to tag a release, see [Publish a plugin](/docs/en/plugins/publish#tag-a-release).

```bash theme={null}
claude plugin tag [path] [options]
```

The `[path]` is the plugin directory, defaulting to the current directory. The command finds the marketplace entry by walking up from that directory to a `.claude-plugin/marketplace.json` that lists the plugin.

| Flag | Description |
| :- | :- |
| `--push` | Push the tag to `--remote` after creating it |
| `--dry-run` | Print what would be tagged without creating the tag |
| `-f, --force` | Skip the dirty-working-tree and tag-already-exists checks |
| `-m, --message <msg>` | Tag annotation message. `%s` stands for the version. Defaults to `<name> <version>` |
| `--remote <name>` | Remote to push to with `--push`. Defaults to `origin` |

Preview the tag for a plugin in a marketplace checkout:

```bash theme={null}
claude plugin tag plugins/formatter --dry-run
```

Claude Code prints the plan:

* The plugin name
* The version and which file it came from
* The matching marketplace entry, when there is one
* The tag name
* The `git tag` and `git push` commands it would run

Without `--dry-run`, Claude Code prints `Created tag formatter--v1.0.0` and either `Pushed to origin` or the push command to run yourself. If the push fails, the tag is still created locally and the command exits with an error.

The command exits `1` and prints the reason when it can't tag safely. Common reasons are:

* No `version` in `plugin.json` or the marketplace entry
* The tag already exists
* The working tree is dirty

### plugin test

Run the tests for a [mod](/docs/en/plugins/mods/overview), a plugin whose code registers event handlers. The command needs no session, sign-in, or network. For how to write a test, see [Test a mod](/docs/en/plugins/mods/test).

```bash theme={null}
claude plugin test [directory]
```

The `[directory]` is the mod's directory, defaulting to the current directory. The command runs every file under it whose name ends in `.test.ts` or `.test.tsx`, and exits with status 1 when a test fails.

Run the tests for a mod in `./first-mod`:

```bash theme={null}
claude plugin test ./first-mod
```

### plugin validate

Validate a plugin manifest, a marketplace manifest, or the skills, agents, and commands in a directory, and exit with a code a CI job can act on. For the create, test, and edit workflow, see [Create a plugin](/docs/en/plugins/create). For what the validator checks in each manifest, see the [plugin manifest reference](/docs/en/plugins/manifest-reference) and the [marketplace reference](/docs/en/plugins/marketplace-reference).

```bash theme={null}
claude plugin validate <path> [options]
```

| Flag | Description |
| :- | :- |
| `--strict` | Treat warnings as errors, so unrecognized fields and missing metadata that the runtime tolerates fail the run |
| `--json` | Output the validation report as one JSON object with the same exit codes. Requires Claude Code v2.1.259 or later |
| `--profile directory` | Fail the run when the [checks against Anthropic's directory](#check-a-plugin-against-anthropics-directory) find a problem that would get a submission refused. Requires Claude Code v2.1.305 or later |

Validate a plugin before committing it:

```bash theme={null}
claude plugin validate ./my-plugin --strict
```

#### Validate a directory

The `<path>` is a [manifest file](#validate-a-manifest-file) or a directory. Given a directory, Claude Code picks what to validate by what it finds there:

* `.claude-plugin/marketplace.json`, when it exists
* Otherwise `.claude-plugin/plugin.json`
* Otherwise the component files, chosen by the directory's name:
  * A directory named `skills`, `agents`, or `commands`: the files inside it
  * A directory named `.claude`: the `skills`, `agents`, and `commands` directories inside it
  * Any other directory: those three directories under its `.claude`

When the directory holds both a `.claude-plugin/marketplace.json` and a `.claude-plugin/plugin.json`, Claude Code validates the marketplace and also the plugin's manifest and component files. This requires Claude Code v2.1.289 or later.

Claude Code doesn't follow symlinks inside the directory you name. What it does depends on where the link is:

* **A linked `skills`, `agents`, or `commands` directory under the plugin or `.claude` root**: Claude Code warns that nothing in it was read.
* **A linked entry inside a `skills`, `agents`, or `commands` directory**: Claude Code skips it and warns, per directory, how many entries it skipped that a session would load.
* **The `skills`, `agents`, or `commands` directory you name is itself a symlink, or its parent `.claude` directory is**: Claude Code reports an error and checks nothing in it. Name the real directory instead.

A few files are not read by a validation run:

* **A `SKILL.md` at the plugin root**: when you run `claude plugin validate` against a plugin directory, Claude Code doesn't check a `SKILL.md` at the plugin root
* **A `CLAUDE.md` at the plugin root**: in a plugin run, Claude Code also warns about a `CLAUDE.md` at the plugin root
* **Plugin files in a marketplace run**: from a marketplace directory, Claude Code doesn't open the skill, agent, or command files of plugins the marketplace lists in other directories, or the MCP server files they bundle. To find errors in those files, validate each plugin directory

#### Validate a manifest file

When the file isn't named `plugin.json` or `marketplace.json` and isn't in a `.claude-plugin` directory, Claude Code decides what it is by its fields. It validates the file as a marketplace in these cases, and otherwise as a plugin manifest:

* `plugins` is an array
* `plugins` and `owner` are both present
* The file has a field that only `marketplace.json` defines, such as `owner`, and none that only `plugin.json` defines, such as `author`

To choose the checks yourself, name the file `plugin.json` or `marketplace.json`. Claude Code validates any other file in a `.claude-plugin` directory as a plugin manifest.

#### Check a plugin against Anthropic's directory

In the output of `claude plugin validate`, the section that starts `Plugin directory checks for` lists findings, such as a missing README. The findings change the [verdict line](#output-and-exit-codes) and the exit code only when you pass `--profile directory`. They come from a subset of the checks that [Anthropic's directory](/docs/en/plugins/publish#submit-to-anthropics-directory) runs on a submitted plugin.

To fail the run on the problems that would get a submission refused, add `--profile directory` to the command in your shell:

```bash theme={null}
claude plugin validate ./my-plugin --profile directory
```

#### Output and exit codes

Claude Code prints the file it validated, any errors and warnings with their paths, and a verdict line. The exit code follows the verdict:

| Exit code | Verdict line | Meaning |
| :- | :- | :- |
| `0` | `Validation passed` or `Validation passed with warnings` | The manifest loads. With `--strict`, no warnings either |
| `1` | `Validation failed` | An error |
| `1` | `Validation failed (--strict treats warnings as errors)` | A warning under `--strict` |
| `1` | A line that starts `Validation failed (--profile directory` | A failure in the [checks against Anthropic's directory](#check-a-plugin-against-anthropics-directory), such as a problem that would get a submission refused |
| `2` | `Unexpected error during validation: <reason>` | The validator itself failed, such as on an unreadable path |

#### JSON validation report

With `--json`, `claude plugin validate` writes its report to stdout as one JSON object with these top-level fields:

* `success`: the same verdict the exit code gives
* `strict`: whether the run treated warnings as errors
* `target`: the resolved path Claude Code validated
* `directory`: the results of the [checks against Anthropic's directory](#check-a-plugin-against-anthropics-directory), or `null` when there was no plugin to check and you didn't pass `--profile directory`. Requires Claude Code v2.1.305 or later
* `manifest`: the manifest's own result, or `null` for a run without a manifest. For a [directory with both a marketplace file and a plugin manifest](#validate-a-directory), this field has the marketplace result, and the plugin's results go in `contents`
* `contents`: results for files with an error, warning, or note, each naming its `file` and carrying `errors`, `warnings`, and `notes` arrays
  * `gatingHooks`: whether each [mod](/docs/en/plugins/mods/overview) hook that can refuse an action, such as a `tool.call` hook, has a [`.catch` handler](/docs/en/plugins/mods/events#handle-a-hook-that-fails). Each item gives `module`, `pattern`, `hook`, and `hasCatch`. Requires Claude Code v2.1.290 or later
  * `modules`: one item per hooks module, with fields such as `hooks` and `uses`, or `null` when it's unknown which code loads. Requires Claude Code v2.1.326 or later
  * `wasm`: the WebAssembly each hooks module compiles. Requires Claude Code v2.1.326 or later
* `provides`: the plugin's components by kind, or `null` when the run can't list them. Requires Claude Code v2.1.326 or later
* `advice`: the [advice](#advice-on-the-readme) of the run. Each entry has `file`, `message`, and `installLine` fields: the README, the advice, and the line to paste. Requires Claude Code v2.1.295 or later
* `hosts`: `named` hosts, plus `unread` plugin parts that could reach others. `null` when the run can't list them. A plugin can reach unlisted hosts. Requires Claude Code v2.1.328 or later

On [exit `2`](#output-and-exit-codes), the command writes nothing to stdout. The error message goes to stderr.

#### Advice on the README

An `Advice` block in the output of `claude plugin validate` means a plugin's README has no line that installs the plugin from a marketplace, and it gives you a line to add. Advice isn't an error or a warning. It requires Claude Code v2.1.295 or later.

For example, validating the `acme-tools` marketplace's directory prints this advice for its `deploy-helper` plugin:

```text theme={null}
Validating marketplace manifest: /path/to/acme-tools/.claude-plugin/marketplace.json

ℹ Advice (does not change the verdict):

  ❯ /path/to/acme-tools/plugins/deploy-helper/README.md: This README has no line that installs "deploy-helper" from a marketplace. Add the install line, which works in one step on Claude Code 2.1.275 or later.
      /plugin install deploy-helper --marketplace acme/tools

✔ Validation passed
```

To clear the advice, paste the suggested line into the README it names, then run `claude plugin validate` again in your shell. The `Advice` block is gone.

If the suggested line holds the placeholder `<owner>/<repo>`, pasting it unchanged doesn't clear the advice. Get the real source first:

* **You validated the plugin's own directory**: when the marketplace lists the plugin from a directory inside its own, validate that directory instead. When it lists the plugin from somewhere else, such as a GitHub repository, fill in `<owner>/<repo>` yourself
* **You validated the marketplace's directory**: Claude Code fills in the source from the `origin` remote of the `.git` directory at the top of that directory. When it can't use that remote, such as when there is none, replace `<owner>/<repo>` with your marketplace's source yourself

An install line you already wrote counts when `plugin install`, or its short form `plugin i`, is followed on the same line by either of these. The `/plugin` and `claude plugin` spellings both count:

* `<plugin>@<marketplace>`, such as `/plugin install deploy-helper@acme-tools`
* The plugin's name and `--marketplace <source>`, such as `/plugin install deploy-helper --marketplace acme/tools`

## claude plugin marketplace commands

Run `claude plugin marketplace <subcommand>` from your shell to add, list, refresh, and remove the marketplaces you install plugins from.

* **Exit codes**: these subcommands follow the [exit-code convention](#claude-plugin-commands) of the plugin commands
* **Scopes**: their `--scope` flag has no `-s` short form

For what a marketplace is and how Claude Code caches it, see [Plugin loading reference](/docs/en/plugins/loading).

### plugin marketplace add

Add a marketplace from a GitHub repository, a git URL, a hosted `marketplace.json`, or a local path, and declare it in a settings file.

```bash theme={null}
claude plugin marketplace add <source> [options]
```

| Flag | Description |
| :- | :- |
| `--scope <scope>` | Settings file to declare the marketplace in: `user`, `project`, or `local`. Defaults to `user` |
| `--sparse <paths...>` | Limit the git checkout to these directories, for monorepos. `github` and `git` sources only |
| `--claudeai` | Read the argument as the name of a [marketplace hosted on claude.ai](/docs/en/plugins/install#add-from-claude-ai) instead of a source. Requires Claude Code v2.1.273 or later |
| `--json` | Print whether the command succeeded, and its message, as one JSON object on the last line of stdout, in the [JSON result format](#json-result-for-marketplace-commands). Has no effect with `--claudeai`. Requires Claude Code v2.1.287 or later |

`<source>` takes any of the forms in the table below, and its form decides the source type and how Claude Code fetches the marketplace. For the resulting source object, see the [marketplace reference](/docs/en/plugins/marketplace-reference#marketplace-sources).

| You type | Source type | How Claude Code fetches it |
| :- | :- | :- |
| `owner/repo`, `owner/repo#ref`, or `owner/repo@ref` | `github` | Clones the GitHub repository, pinned to `ref` when given. Owner and repo must follow GitHub naming rules |
| `user@host:path[.git][#ref]` | `git` | Clones over SSH |
| An `http://` or `https://` URL that ends in `.git[#ref]` or contains `/_git/`, such as `https://example.com/repo.git` | `git` | Clones the URL, including Azure DevOps URLs |
| `https://github.com/owner/repo` or `https://gitlab.com/namespace/project`, or the same over `http://` | `git` | Clones the URL after appending `.git` |
| Any other `http://` or `https://` URL, including a self-hosted git host without `.git` | `url` | Fetches the URL as a `marketplace.json`. To clone a repository there instead, append `.git` |
| `./path`, `../path`, `/path`, or `~/path` to a directory | `directory` | Reads the directory in place. On Windows, `.\`, `..\`, and `C:\` forms also work |
| The same path forms, to a `.json` file | `file` | Reads the file in place |

For a host whose clone URLs don't carry the `.git` suffix, such as AWS CodeCommit, add the marketplace as a git entry in [`extraKnownMarketplaces`](/docs/en/settings-reference#extraknownmarketplaces) instead. Claude Code clones a git entry whether or not its URL ends in `.git`.

Claude Code also clones a `gitlab.com` URL with nested subgroups, such as `https://gitlab.com/group/subgroup/project`.

Add a marketplace and share it with the project:

```bash theme={null}
claude plugin marketplace add your-org/your-marketplace --scope project
```

Claude Code prints `Successfully added marketplace: your-marketplace (declared in project settings)`, using the `name` from the marketplace's own manifest. A repeat add or an invalid source prints one of these results instead:

* **Marketplace already on disk**: the output is `Marketplace 'your-marketplace' already on disk — declared in project settings` and the exit code is `0`
* **Unrecognized source**: the output is `Invalid marketplace source format. Try: owner/repo, https://..., or ./path` and the exit code is `1`
* **Bare host such as `gitlab.example.com/team/plugins`**: the add fails as an invalid `owner/repo` shorthand, and the message tells you to add `https://` or use a local path

Add a [marketplace hosted on claude.ai](/docs/en/plugins/install#add-from-claude-ai) by the name printed in the `From claude.ai:` section of `claude plugin marketplace list`:

```bash theme={null}
claude plugin marketplace add --claudeai claudeai-organization-library
```

With `--claudeai`, the command refuses `--scope` and `--sparse`. The marketplace is hosted for your account, not declared in a settings file, so you can't share it through a project's `.claude/settings.json`.

### plugin marketplace list

List every marketplace you've added, with its source.

```bash theme={null}
claude plugin marketplace list [options]
```

| Flag | Description |
| :- | :- |
| `--json` | Print the list as JSON |

Claude Code prints `Configured marketplaces:` and one `Source:` line per marketplace, or `No marketplaces configured`.

With `--json`, Claude Code prints an array with one object per marketplace, carrying the fields below. Every field is a string.

| Field | Description |
| :- | :- |
| `name` | The marketplace's name |
| `source` | `github`, `git`, `url`, `directory`, `file`, or `claudeai` |
| `repo` | `owner/repo`. `github` sources only |
| `url` | The clone or fetch URL. `git` and `url` sources only |
| `path` | The local path. `directory` and `file` sources only |
| `ref` | The pinned branch, tag, or commit SHA. `github` and `git` sources, only when pinned |
| `installLocation` | Where Claude Code cached the marketplace |

An added [claude.ai marketplace](/docs/en/plugins/install#add-from-claude-ai) has no local clone, so its entry carries its claude.ai identifiers, `marketplaceId` and `organizationUuid`, in place of `installLocation`. It also carries `scope` when one is recorded, and `status`.

If your terminal sessions [sync plugins from your claude.ai account](/docs/en/plugins/loading#synced-plugins), the text listing ends with a `From claude.ai:` section. That section names the marketplaces claude.ai lists for your account that you haven't added, both git-based and hosted. It requires Claude Code v2.1.273 or later.

To add a marketplace from that section, see [Add a marketplace from claude.ai](/docs/en/plugins/install#add-from-claude-ai).

The `--json` output covers configured marketplaces only and leaves the section out.

### plugin marketplace remove

Remove a marketplace's declaration from your settings. `rm` is an alias for `remove`.

> [!WARNING]
>
> When you remove a marketplace from the last scope that declares it, Claude Code also deletes its cache and uninstalls every plugin you installed from it. It also deletes their saved [options and secrets](/docs/en/plugins/manifest-reference#user-configuration) and [data](/docs/en/plugins/components#path-variables-and-persistent-data) where it can.
>
> To refresh a marketplace without losing its plugins, run `plugin marketplace update` instead.

```bash theme={null}
claude plugin marketplace remove <name> [options]
```

The `<name>` is the marketplace name that `plugin marketplace list` shows, not the source you passed to `add`.

| Flag | Description |
| :- | :- |
| `--scope <scope>` | Remove the declaration from one settings scope: `user`, `project`, or `local`. Without it, Claude Code removes the declaration from every scope |
| `--json` | Print whether the command succeeded, and its message, as one JSON object on the last line of stdout, in the [JSON result format](#json-result-for-marketplace-commands). Requires Claude Code v2.1.287 or later |

Remove a marketplace from every scope:

```bash theme={null}
claude plugin marketplace remove your-marketplace
```

Claude Code prints `Successfully removed marketplace: your-marketplace`. When the command uninstalls plugins, the output lists them under a line such as `Also uninstalled 2 plugins from this marketplace:`. To use one of them again, add the marketplace back and reinstall the plugin.

If you scope to a settings file that doesn't declare the marketplace, the command fails with `Marketplace 'your-marketplace' is not declared in project settings. Omit --scope to remove it from all scopes.`

### plugin marketplace update

Refresh one marketplace, or every marketplace, from its source to fetch new plugins and versions. A marketplace added with a branch or tag `ref` updates to the latest commit of that ref, not the repository's default branch.

```bash theme={null}
claude plugin marketplace update [name] [options]
```

| Flag | Description |
| :- | :- |
| `--json` | Print whether the command succeeded, and its message, as one JSON object on the last line of stdout, in the [JSON result format](#json-result-for-marketplace-commands). Without a name, the command refuses `--json` and exits `1`. Requires Claude Code v2.1.287 or later |

Refresh one marketplace:

```bash theme={null}
claude plugin marketplace update your-marketplace
```

Claude Code prints `Successfully updated marketplace: your-marketplace`. When you omit the name, it prints a count such as `Successfully updated 2 marketplaces`.

## /plugin in a session

In an interactive terminal session, `/plugin` opens the plugin panel. `/plugins` and `/marketplace` are aliases for `/plugin`.

In a `claude -p` run, Claude Code replies that `/plugin` isn't available in this environment.

For which surfaces have `/plugin`, how to install without it, and what each panel tab shows, see [Install and manage plugins](/docs/en/plugins/install).

A `<plugin>` is a plugin `name` or `name@marketplace`.

This table lists the `/plugin` commands for an interactive terminal session. For other subcommands, such as `update`, run `claude plugin` in your shell.

| Command | Aliases | What it does |
| :- | :- | :- |
| `/plugin` | | Opens the panel on the **Discover** tab |
| `/plugin help` | | Prints the list of `/plugin` subcommands inline. Requires Claude Code v2.1.337 or later |
| `/plugin list [--enabled\|--disabled]` | `ls` | Prints your marketplace-installed plugins inline, with version, scope, and status. A filter flag shows only that state. A plugin whose enable state hasn't been applied yet is marked `run /reload-plugins to apply` |
| `/plugin errors` | | Opens the **Errors** tab, in sessions where [`/notifications`](/docs/en/commands#all-commands) is available. Anywhere else it opens the panel on the **Discover** tab |
| `/plugin install` | `i` | Opens the **Discover** tab |
| `/plugin install <plugin>` | `i` | With `name` alone, opens the plugin's details in the **Discover** tab. If you type `name@marketplace`, the plugin [installs at user scope](/docs/en/plugins/install#install-a-plugin) on v2.1.339 or later |
| `/plugin install <git address>` | `i` | Installs the repository's plugin at user scope when you [type the command](/docs/en/plugins/install#install-from-a-git-address). With several plugins in the repository, lists their names instead. If you pass a path, you see [`Marketplace "<name>" not found`](/docs/en/plugins/troubleshooting#marketplace-not-found). Requires Claude Code v2.1.337 or later |
| `/plugin install <plugin> --marketplace <source>` | `i` | Adds the marketplace at `<source>` if you haven't added it yet, then installs the plugin or opens its details. See [Add a marketplace and install in one command](/docs/en/plugins/install#add-a-marketplace-and-install-in-one-command). Requires Claude Code v2.1.275 or later |
| `/plugin manage` | | Opens the **Installed** tab |
| `/plugin stats` | | Opens the **Stats** tab, in sessions where [`/skill-doctor`](/docs/en/skills#find-unused-skills) is available. Anywhere else it opens the panel on the **Discover** tab |
| `/plugin enable <plugin>` | | Opens the plugin on the **Installed** or **Built-in** tab and enables it |
| `/plugin disable <plugin>` | | Opens the plugin on the **Installed** or **Built-in** tab and disables it |
| `/plugin uninstall <plugin>` | | Opens the **Installed** tab at the plugin and uninstalls it |
| `/plugin configure <plugin>` | `config` | Opens the plugin's [`userConfig`](/docs/en/plugins/manifest-reference#user-configuration) dialog, or reports that the plugin declares none |
| `/plugin validate <path>` | | Prints the validation result inline |
| `/plugin tag [path] [--push] [--dry-run] [--force]` | | Creates the release tag as `claude plugin tag` does. Accepts `--push`, `--dry-run`, and `--force` or `-f`; with any other flag or an extra argument, Claude Code prints usage instead |
| `/plugin marketplace` | `market` | Does nothing visible. Pass `add`, `list`, `update`, or `remove` |
| `/plugin marketplace add [source]` | `market add` | With a source, adds it and reports the result. Without one, opens the **Add marketplace** input |
| `/plugin marketplace list` | `market list` | Prints your marketplace names inline |
| `/plugin marketplace update [name]` | `market update` | Opens the **Marketplaces** tab. With a name, refreshes that marketplace there |
| `/plugin marketplace remove [name]` | `market remove`, `market rm`, `marketplace rm` | Opens the **Marketplaces** tab. With a name, removes that marketplace there |

If you run `/plugin disable`, `uninstall`, or `configure` on a plugin that isn't built in or on the **Installed** tab, you see a message ending in `installed in this project`.

## /reload-plugins

Apply pending plugin changes to the running session without restarting it. Pending changes are plugins you installed, updated, enabled, disabled, or edited on disk since the session started.

When you close the `/plugin` panel with pending changes you made in it, Claude Code runs `/reload-plugins` for you. Run it yourself after plugin changes that happen outside the panel, such as a `claude plugin` command you ran in another terminal.

```text theme={null}
/reload-plugins [--force]
```

| Flag | Description |
| :- | :- |
| `--force` | Apply the reload even when it would invalidate the prompt cache. `force` without dashes works too |

### Reload summary

Claude Code reloads every active plugin and prints one summary line, `Reloaded: N plugins · N skills · N agents · N hooks · N plugin MCP servers · N plugin LSP servers`, omitting the plugin MCP server count in a session without an interactive terminal. When any plugin failed, the summary adds `N errors during load. Run /plugin for details.`

The skills count covers every skill a plugin provides, both its `commands/` entries and its `SKILL.md` skills. The agents count is the number of agents loaded in the session, including ones that don't come from plugins.

### Dependencies installed during a reload

When a reloaded plugin is missing a [dependency](/docs/en/plugins/dependencies) that Claude Code can resolve, Claude Code installs the dependency. When the reload applies, the summary includes `(+ N dependencies: <names>) resolved`. If Claude Code [doesn't apply the reload](#reloads-that-change-mcp-tools) or the summary shows `installed but not applied`, run `/reload-plugins --force`.

### Reloads that change MCP tools

When the reload would add or remove a plugin MCP server or the `LSP` tool, and that change would invalidate the [prompt cache](/docs/en/prompt-caching#enabling-or-disabling-a-plugin), Claude Code doesn't apply the reload. It prints a line such as `This reload changes MCP tools (<server>) — your next message will re-read the whole conversation instead of using the cache. Run /reload-plugins --force to apply.` Pass `--force` to apply it anyway.

### Sessions without an interactive terminal

`/reload-plugins` also runs in sessions without an interactive terminal, such as the desktop app, the Agent SDK, and [non-interactive mode](/docs/en/headless) with `-p`. Requires Claude Code v2.1.260 or later.

In those sessions, the command runs only when you type it into the session yourself, such as in the `-p` prompt or the desktop app's prompt box. When it arrives another way, such as through [Remote Control](/docs/en/remote-control) or a message relayed from Slack, the command replies `/reload-plugins isn't available over a remote connection in this session.` and reloads nothing.

The reload in those sessions doesn't connect or disconnect plugin MCP servers. Those changes take effect in your next session.

## Flags that load a plugin for one session

Two `claude` flags load a plugin for one session only, without installing it. Both are repeatable.

Plugin authors use them to test a plugin before publishing. For the load-edit-reload workflow, see [Develop without a marketplace](/docs/en/plugins/create#develop-without-a-marketplace).

| Flag | Description | Example |
| :- | :- | :- |
| `--plugin-dir <path>` | Load a plugin from a directory or `.zip` archive, or several from a [folder of plugins](/docs/en/plugins/create#load-a-folder-of-plugins). Each flag takes one path | `claude --plugin-dir ./my-plugin --plugin-dir ./other.zip` |
| `--plugin-url <url>` | Fetch a plugin `.zip` archive from a URL. Repeat the flag, or pass several URLs space-separated in one quoted value | `claude --plugin-url "https://example.com/a.zip https://example.com/b.zip"` |

A plugin that either flag loads is a session-only plugin. [`claude plugin list`](#plugin-list) shows it only when the same flag precedes the subcommand, as in `claude --plugin-dir ./my-plugin plugin list`. The plugin appears as `<name>@inline` under a heading that begins `Session-only plugins`, and `--json` reports its `scope` as `session`.

When a session-only plugin shares a name with an installed plugin, Claude Code loads the session-only copy for that session and skips the installed one. The installed copy loads instead if you disabled the session-only copy with `claude plugin disable <name>@inline`, or if managed settings lock that plugin name. For the precedence, see [Plugin loading reference](/docs/en/plugins/loading#name-conflicts).

An administrator can reject both flags, and folders named in the [`CLAUDE_CODE_PLUGIN_DIRS`](/docs/en/env-vars#variables) variable, with the managed [`disableSideloadFlags`](/docs/en/settings-reference#disablesideloadflags) setting. Claude Code then prints that the flag is disabled by your organization's managed settings and exits `1` without starting.

From the Agent SDK, the [`plugins`](/docs/en/agent-sdk/plugins) option is the equivalent of `--plugin-dir`.

## Next steps

* [Install and manage plugins](/docs/en/plugins/install): the same operations as steps, with what you see at each one
* [Plugin loading reference](/docs/en/plugins/loading): what each command changes on disk and which scope takes effect
* [Troubleshoot plugins](/docs/en/plugins/troubleshooting): install, marketplace, load, and validation error messages with their fixes
* [Plugin manifest reference](/docs/en/plugins/manifest-reference): the fields `claude plugin validate` checks