# Code intelligence plugins
Source: https://code.claude.com/docs/en/plugins/code-intelligence

Install a language server plugin so Claude sees type errors after edits and navigates code by symbol, and answer the LSP plugin recommendation dialog.

A code intelligence plugin gives Claude the live diagnostics and go-to-definition that your editor has, so Claude catches type errors and missing imports that its own edits introduce before you run your build, and finds definitions and references by symbol instead of by text search.

Each plugin connects Claude Code to a language server for one language through the Language Server Protocol (LSP). You install the plugin from Anthropic's official marketplace and the language server binary on your machine.

> [!NOTE]
>
> Code intelligence plugins work in terminal sessions. In [cloud sessions](/docs/en/claude-code-on-the-web), Claude Code doesn't start plugin language servers, so Claude gets no diagnostics or code navigation there. To write your own language server plugin, or to connect a language server that has no plugin, see [LSP servers in plugin components](/docs/en/plugins/components#lsp-servers).

To get started, find your language in the table under [Install a code intelligence plugin](#install-a-code-intelligence-plugin). The plugins in that table come from Anthropic's [official plugin marketplace](/docs/en/plugins/anthropic-marketplaces).

If you already saw an **LSP plugin recommendation** dialog, see [Accept or dismiss the recommendation dialog](#accept-or-dismiss-the-recommendation-dialog) for what each choice does.

## Install a code intelligence plugin

A code intelligence plugin tells Claude Code which command starts the language server and which file extensions it handles. Install the language server binary first, then the plugin, then confirm the server starts.

**1. Install the language server binary**

Install the binary for your language. The following table lists languages with their plugin and binary. If your language isn't listed, see [Add a language without an official plugin](#add-a-language-without-an-official-plugin).

| Language | Plugin | Binary |
| :- | :- | :- |
| C/C++ | [`clangd-lsp`](https://github.com/anthropics/claude-plugins-official/tree/main/plugins/clangd-lsp) | `clangd` |
| C# | [`csharp-lsp`](https://github.com/anthropics/claude-plugins-official/tree/main/plugins/csharp-lsp) | `csharp-ls`, a .NET tool |
| Go | [`gopls-lsp`](https://github.com/anthropics/claude-plugins-official/tree/main/plugins/gopls-lsp) | `gopls`, installed with `go install` |
| Java | [`jdtls-lsp`](https://github.com/anthropics/claude-plugins-official/tree/main/plugins/jdtls-lsp) | `jdtls`, from Eclipse JDT.LS |
| Kotlin | [`kotlin-lsp`](https://github.com/anthropics/claude-plugins-official/tree/main/plugins/kotlin-lsp) | `kotlin-lsp`, from JetBrains' Homebrew tap |
| Liquid | [`liquid-lsp`](https://github.com/Shopify/liquid-skills/tree/main/plugins/liquid-lsp) | `shopify`, from the Shopify CLI |
| Lua | [`lua-lsp`](https://github.com/anthropics/claude-plugins-official/tree/main/plugins/lua-lsp) | `lua-language-server`, from Homebrew, a Linux package manager or its releases page |
| PHP | [`php-lsp`](https://github.com/anthropics/claude-plugins-official/tree/main/plugins/php-lsp) | `intelephense`, installed with npm |
| Python | [`pyright-lsp`](https://github.com/anthropics/claude-plugins-official/tree/main/plugins/pyright-lsp) | `pyright-langserver`, from the `pyright` package |
| Ruby | [`ruby-lsp`](https://github.com/anthropics/claude-plugins-official/tree/main/plugins/ruby-lsp) | `ruby-lsp`, a gem |
| Rust | [`rust-analyzer-lsp`](https://github.com/anthropics/claude-plugins-official/tree/main/plugins/rust-analyzer-lsp) | `rust-analyzer`, a rustup component |
| Swift | [`swift-lsp`](https://github.com/anthropics/claude-plugins-official/tree/main/plugins/swift-lsp) | `sourcekit-lsp`, included with the Swift toolchain |
| TypeScript and JavaScript | [`typescript-lsp`](https://github.com/anthropics/claude-plugins-official/tree/main/plugins/typescript-lsp) | `typescript-language-server`, installed with npm |

Anthropic maintains every plugin in the table except `liquid-lsp`, which Shopify maintains and the official marketplace lists.

To find the command that installs the binary, follow the plugin's link in the table to its README. For TypeScript, that command is `npm install -g typescript-language-server typescript`.

After you install the binary, confirm it's on the `PATH` of the shell you start `claude` from, for example with `which typescript-language-server`, or `Get-Command typescript-language-server` in PowerShell.

**2. Install the plugin**

To install the plugin in VS Code or the desktop app, follow [Install a plugin](/docs/en/plugins/install#install-a-plugin).

In a terminal, run `claude`. Paste this command at its prompt and replace `typescript-lsp` with your language's plugin:

```
/plugin install typescript-lsp@claude-plugins-official
```

In the panel that opens, select **Install for you (user scope)**. The install is done when you see `Plugin is now active.`

To fix an install error, search for its message in [Troubleshoot plugins](/docs/en/plugins/troubleshooting).

**3. Confirm the server starts**

The language server starts the first time Claude edits a file with one of the plugin's extensions. To see it work, ask Claude to introduce a type error in a file of that language and then fix it. Then check the conversation for a diagnostics line:

* **A diagnostics line appears**: `Found N new diagnostic issues in M files (ctrl+o to expand)` under the edit that introduced the error means the server started.
* **No diagnostics line appears**: run `/plugin` and open the **Errors** tab. A row reading `Executable not found in $PATH: "<binary>"` names the binary to install. If the tab has no such row, see [Troubleshoot code intelligence](#troubleshoot-code-intelligence).

After you install a missing binary, Claude Code tries again the next time Claude edits a matching file. If you installed the binary into a directory that isn't on the `PATH` of the shell you started `claude` from, start a new session from a shell where it is.

## See what Claude gains

With a language server running, Claude gains diagnostics and code navigation:

* **Diagnostics after edits**: after Claude edits or writes files the server handles, Claude receives the errors and warnings the server reports. It sees a type error, missing import, or syntax error it introduced without running a compiler.
* **Code navigation**: Claude has an `LSP` tool that looks up symbols through the server. The tool is read-only. For what Claude can look up with the tool, see [LSP tool behavior](/docs/en/tools-reference#lsp-tool-behavior).

### Read the diagnostics yourself

After Claude edits a file the server handles, the conversation shows only the `Found N new diagnostic issues` summary. To read the issues themselves, press **Ctrl+O**.

## Accept or dismiss the recommendation dialog

If a language server binary is already on your `PATH` and the plugin that uses it isn't installed, Claude Code offers to install the plugin for you in a dialog titled **LSP plugin recommendation**.

### When the recommendation dialog appears

The **LSP plugin recommendation** dialog can appear after Claude edits a file. These conditions affect whether it appears and which plugin it offers:

* **A plugin matches the file**: one of the marketplaces you've added, or the official marketplace Claude Code registered for you, lists a code intelligence plugin for that file's extension, and the plugin's binary is installed.
* **Official first**: when more than one marketplace offers a plugin for the extension, the dialog offers the official marketplace's plugin.
* **Once per session**: the dialog appears at most once in a session, for the first matching file Claude edits.

### Respond to the recommendation dialog

The **LSP plugin recommendation** dialog names the plugin and offers these choices:

* **Yes, install**: Claude Code installs the plugin for your user account. If you see `restart to apply`, start a new session to load the language server.
* **Not now**: the dialog closes, and a later session can offer the plugin again. Pressing **Esc** does the same.
* **Never for this plugin**: the dialog stops appearing for that plugin.
* **Disable all LSP recommendations**: the dialog stops appearing for every language.

If you don't choose an option, Claude Code closes it after 30 seconds and counts that as ignored. The count is kept across sessions. After five ignored dialogs, Claude Code stops recommending plugins, the same as if you'd chosen **Disable all LSP recommendations**.

### Turn recommendations back on

The **LSP plugin recommendation** dialog stops appearing after you choose **Disable all LSP recommendations** or ignore it five times.

* **Disabled or ignored five times**: to turn it back on in either case, remove the `lspRecommendationDisabled` and `lspRecommendationIgnoredCount` keys from `~/.claude.json`, Claude Code's own configuration file.
* **Never for this plugin**: if you chose **Never for this plugin** and want that plugin offered again, remove its `name@marketplace` id from the `lspRecommendationNeverPlugins` list in the same file.

## Troubleshoot code intelligence

The plugins troubleshooting page covers the symptoms specific to code intelligence plugins under [Language server doesn't start, uses too much memory, or reports wrong diagnostics](/docs/en/plugins/troubleshooting#language-server-doesnt-start):

* **The language server doesn't start**: you see `Executable not found in $PATH` in the **Errors** tab of `/plugin`, or Claude never reports diagnostics for the language.
* **High memory use**: memory use increases while the server indexes the project.
* **False positive diagnostics in a monorepo**: diagnostics report imports as unresolved when they aren't.

## Add a language without an official plugin

If your language isn't in the [table of official plugins](#install-a-code-intelligence-plugin), you can still connect a language server.

1. Write a plugin with an `.lsp.json` file that names the server command and the file extensions it handles.
2. Then load the plugin with [`--plugin-dir`](/docs/en/plugins/cli-reference#flags-that-load-a-plugin-for-one-session) or publish it to a marketplace.

For the file's fields and a worked example, see [LSP servers in plugin components](/docs/en/plugins/components#lsp-servers).

## Next steps

* [LSP servers in plugin components](/docs/en/plugins/components#lsp-servers): write the `.lsp.json` for a language server that has no official plugin
* [Install and manage plugins](/docs/en/plugins/install): scopes, updates, and uninstalling
* [Troubleshoot plugins](/docs/en/plugins/troubleshooting): load errors beyond the language-server ones on this page
* [Find plugins in the official marketplace](/docs/en/plugins/anthropic-marketplaces#find-plugins-in-the-official-marketplace): where to browse the rest of the official marketplace