# Add components to a plugin
Source: https://code.claude.com/docs/en/plugins/components

Add skills, hooks, MCP servers, and other component types to a Claude Code plugin, with an example that validates for each.

A Claude Code plugin is built from components, such as skills, agents, hooks, and MCP servers. Each component has a default folder in the plugin, an optional manifest key in `.claude-plugin/plugin.json` that replaces or adds to that folder, and a name the user sees. For each key's full field table, see the [manifest reference](/docs/en/plugins/manifest-reference#fields).

Use this page to add a component to a plugin that already loads.

After you add a component, run `/reload-plugins` in a running session or start a new one so Claude Code loads it. To check the component's file before loading it, run [`claude plugin validate .`](/docs/en/plugins/cli-reference#plugin-validate) in your shell from the plugin directory.

> [!NOTE]
>
> These cases are covered on other pages:
>
> * **Building your first plugin**: start with [Create a plugin](/docs/en/plugins/create)
> * **Installing someone else's plugin**: see [Install plugins](/docs/en/plugins/install)
> * **Your plugin's users are on claude.ai or in Cowork**: a different set of components loads there. See [Plugin structure and testing](https://claude.com/docs/plugins/build) and the [component support table](https://claude.com/docs/plugins/platform-support#compare-component-support-by-app)

## Explore the plugin directory

The explorer shows an example plugin, `my-plugin`, that has these components in their default locations:

* A review skill and an `about` command
* A security-review subagent
* A hook that formats files after Claude edits them, and the `scripts/` folder it calls
* A log monitor
* An output style and a color theme
* A route-audit workflow
* A `hello-plugin` executable
* A local MCP server and a Go language server

Each file is the smallest valid example of its format, there to show the shape rather than to be useful: a real skill or agent carries full instructions and often supporting files, and a real hook or monitor does real work. The sections after the explorer use the same files as their examples and link to fuller ones. Select a file or folder to read what it's for, see what goes in it, and find the section that covers it.

my-plugin/

The [manifest](/docs/en/plugins/manifest-reference) is the `plugin.json` file in a plugin's `.claude-plugin/` directory. It contains the plugin's metadata and the `userConfig` values that Claude Code prompts the user for. Claude Code loads a plugin without one. Inside the file, only `name` is required. In this one, `description` is the text users see for the plugin in `/plugin`, and `version` keeps users on that version until you change it:

```json theme={null}
{
  "name": "my-plugin",
  "version": "1.0.0",
  "description": "Review, formatting, and database tools for this team"
}
```

A [skill](/docs/en/skills) is a `SKILL.md` file. Save each skill in its own directory under `skills/`. Claude reads every skill's `description`, and when what the user asks for matches it, such as asking Claude to review a pull request here, Claude loads the skill's instructions and follows them. The user can also run it directly as `/my-plugin:review`:

```markdown theme={null}
---
description: Reviews a pull request for style and test coverage. Use when asked to review code.
---

Review the changed files. Report style problems first, then missing tests.
```

A command is a single Markdown file the user runs by name. Commands are the older format: a skill runs by name the same way and can also carry supporting files in its own directory, so write new ones as skills and keep `commands/` for files you already have. This file becomes `/my-plugin:about` and takes the same frontmatter as a skill:

```markdown theme={null}
---
description: Summarize the repository
---

Summarize what this repository does in three sentences.
```

A [subagent](/docs/en/sub-agents) is a separate assistant, with its own instructions and its own context window, that Claude can delegate a task to and get a result back from. Each Markdown file under `agents/` defines one: the frontmatter names it and says when to use it, and the body is its system prompt. This one is named `my-plugin:security-reviewer`, and the user can invoke it with `@agent-my-plugin:security-reviewer`:

```markdown theme={null}
---
name: security-reviewer
description: Reviews code changes for security issues. Use after edits to authentication or input handling.
model: sonnet
---

You are a security reviewer. Read the changed files and report injection, authentication, and secrets-handling risks.
```

A [hook](/docs/en/hooks-guide) runs something automatically at a point in Claude Code's lifecycle, such as after every file edit: a shell command, an HTTP request, an MCP tool call, a prompt to a model, or a subagent. Save the plugin's hooks in `hooks/hooks.json` at the plugin root. This one runs the plugin's `scripts/format.sh` after Claude writes or edits a file:

```json theme={null}
{
  "hooks": {
    "PostToolUse": [
      {
        "matcher": "Write|Edit",
        "hooks": [
          {
            "type": "command",
            "command": "\"${CLAUDE_PLUGIN_ROOT}/scripts/format.sh\""
          }
        ]
      }
    ]
  }
}
```

A monitor is a shell command that Claude Code starts in the background when the session starts and keeps running until it ends. What it prints reaches Claude as notifications. A `when` field can instead start it the first time a named skill runs. This one tails an error log:

```json theme={null}
[
  {
    "name": "error-log",
    "command": "tail -F ./logs/error.log",
    "description": "Application error log"
  }
]
```

A plugin can include [output styles](/docs/en/output-styles), which change how Claude formats and phrases its replies. Save each output style as `output-styles/<name>.md`. This one appears in `/output-style` as `my-plugin:terse`:

```markdown theme={null}
---
name: terse
description: Answer in as few words as possible
keep-coding-instructions: true
---

Keep every reply short. Skip preambles and summaries.
```

A plugin can include [color themes](/docs/en/terminal-config#create-a-custom-theme) for the Claude Code interface. Save each theme as `themes/<slug>.json`. This one appears in `/theme` as `Dracula`, marked as from `my-plugin`:

```json theme={null}
{
  "name": "Dracula",
  "base": "dark",
  "overrides": {
    "claude": "#bd93f9",
    "error": "#ff5555"
  }
}
```

The `workflows/` folder holds [workflow](/docs/en/workflows) `.js` files: a `meta` block, then a script body that orchestrates several subagents. This one runs as `/my-plugin:audit-routes`:

```javascript theme={null}
export const meta = {
  name: 'audit-routes',
  description: 'Audit every route handler for missing auth checks',
}

const found = await agent('List every .ts file under src/routes/.', {
  schema: { type: 'object', required: ['files'], properties: { files: { type: 'array', items: { type: 'string' } } } },
})

const audits = await pipeline(found.files, file =>
  agent(`Audit ${file} for missing authentication checks.`, { label: file }),
)

return audits.filter(Boolean)
```

`bin/` is how a plugin ships a command-line tool. While the plugin is enabled, Claude Code puts this folder on the `PATH` of the shell it runs commands in, so Claude, or a skill's instructions, can run the tool by name without the user installing anything. With this [executable](#executables) in place, `hello-plugin` is a command Claude can run:

```bash theme={null}
#!/bin/bash
echo "hello from my-plugin"
```

The hook in `hooks/hooks.json` runs the script at `${CLAUDE_PLUGIN_ROOT}/scripts/format.sh`. The hook finds the script by that path, so the folder name `scripts/` is only a convention.

This script uses [`jq`](https://jqlang.org/) to read the edited file's path from the hook's input, then formats that file with Prettier:

```bash theme={null}
#!/bin/bash
f=$(jq -r '.tool_input.file_path') && npx prettier --write --ignore-unknown "$f"
```

An [MCP server](/docs/en/mcp) gives Claude tools from an external system. Declare it in `.mcp.json` at the plugin root. This one starts a local server from a script inside the plugin, and appears in `/mcp` as `plugin:my-plugin:db`:

```json theme={null}
{
  "mcpServers": {
    "db": {
      "command": "node",
      "args": ["${CLAUDE_PLUGIN_ROOT}/server.js"]
    }
  }
}
```

An LSP server gives Claude [diagnostics and code navigation](/docs/en/plugins/code-intelligence) for a language. Declare the server in `.lsp.json` at the plugin root. This one connects the Go language server for `.go` files:

```json theme={null}
{
  "gopls": {
    "command": "gopls",
    "args": ["serve"],
    "extensionToLanguage": {
      ".go": "go"
    }
  }
}
```

## Add each kind of component

Each section below covers one kind of component: where its files go in the plugin, an example that validates, what the user sees once the plugin loads, and the manifest key that changes the default location. Add the ones your plugin needs; none is required.

### Skills

A [skill](/docs/en/skills) is a `SKILL.md` file that Claude can load when its description matches the task. The user can also run it as a command. Save each skill in its own directory under `skills/`:

```text theme={null}
my-plugin/
├── .claude-plugin/
│   └── plugin.json
└── skills/
    └── review/
        └── SKILL.md
```

Give the `SKILL.md` a `description` so Claude knows when to use it:

```markdown skills/review/SKILL.md theme={null}
---
description: Reviews a pull request for style and test coverage. Use when asked to review code.
---

Review the changed files. Report style problems first, then missing tests.
```

After you load the plugin, `/my-plugin:review` runs the skill. The command name and who can invoke it follow these rules:

* **Command name**: `/<plugin>:<directory>`, so `skills/review/SKILL.md` in `my-plugin` is `/my-plugin:review`. If you set `name` in the frontmatter, it replaces the last segment and the plugin prefix stays. See [how a skill gets its command name](/docs/en/skills#how-a-skill-gets-its-command-name)
* **Who invokes it**: Claude, the user, or both, controlled by frontmatter. See [Control who invokes a skill](/docs/en/skills#control-who-invokes-a-skill)

You can also place skills outside the default `skills/` directory:

* **Additional directories**: list them in the `skills` manifest key. They add to the default `skills/` scan rather than replacing it, unlike `commands` and `agents`
* **A single skill at the plugin root**: with no `skills/` directory and no `skills` manifest key, a `SKILL.md` at the plugin root loads as one skill. Set `name` in its frontmatter, because otherwise a marketplace install names the skill after its [cache directory](/docs/en/plugins/loading#find-plugins-on-disk) rather than your plugin

To include instructions in a plugin, write them as a skill. Claude Code doesn't load a `CLAUDE.md` at the plugin root, and `claude plugin validate` warns `CLAUDE.md at the plugin root is not loaded as project context`.

If a rule must hold every time, such as [blocking edits to protected files](/docs/en/hooks-guide#block-edits-to-protected-files), add it to the plugin as a [hook](#hooks). To choose between a hook and a skill, see the Hook vs Skill tab under [Compare similar features](/docs/en/features-overview#compare-similar-features). If you also publish an MCP server, see [Choose between plugin skills and MCP skills](/docs/en/mcp#choose-between-plugin-skills-and-mcp-skills) to decide where each skill goes.

For frontmatter fields and supporting files, see [Skills](/docs/en/skills).

### Commands

A command is a single Markdown file the user runs by name, such as `/my-plugin:about`.

> [!NOTE]
>
> Commands are the older format, and [skills](#skills) supersede them for new work. A skill runs by name the same way, and it can also carry supporting files in its directory. Keep `commands/` for files you're moving over from `.claude/commands/`.

Save a command at `commands/<file>.md` and it becomes `/<plugin>:<file>`. A subdirectory adds a segment, so `commands/db/migrate.md` is `/my-plugin:db:migrate`.

Command files take the same frontmatter as skills.

#### Define commands in the manifest

You only need this if you want to keep command files somewhere other than `commands/`, or to define a short command inside `plugin.json` without a separate Markdown file. Set the `commands` manifest key, and Claude Code reads it instead of scanning `commands/`. The key takes a path, an array of paths, or an object that maps each command name to either a `source` file or inline `content`.

This manifest defines `/my-plugin:about` inline, with no Markdown file:

```json .claude-plugin/plugin.json theme={null}
{
  "name": "my-plugin",
  "commands": {
    "about": {
      "content": "Summarize what this repository does in three sentences.",
      "description": "Summarize the repository"
    }
  }
}
```

Load the plugin and run `/my-plugin:about` in the session to confirm it loaded.

For the full key syntax, see [`commands`](/docs/en/plugins/manifest-reference#commands).

### Agents

A [subagent](/docs/en/sub-agents) is a separate assistant, with its own instructions and context window, that Claude can delegate a task to. Each Markdown file under `agents/` defines one:

```markdown agents/security-reviewer.md theme={null}
---
name: security-reviewer
description: Reviews code changes for security issues. Use after edits to authentication or input handling.
model: sonnet
---

You are a security reviewer. Read the changed files and report injection, authentication, and secrets-handling risks.
```

This agent is named `my-plugin:security-reviewer`, and the user can [invoke it explicitly](/docs/en/sub-agents#invoke-subagents-explicitly) with `@agent-my-plugin:security-reviewer`. The name form is `<plugin>:<name>`, where `<name>` comes from the frontmatter `name` field, or from the file name when that field is missing.

The `agents` manifest key replaces the `agents/` scan.

#### Organize agents in subfolders

You can put plugin agent files in subfolders of `agents/`. Claude Code [loads them recursively](/docs/en/sub-agents#choose-the-subagent-scope) and joins the plugin name, each subfolder name, and the file name with colons to form the agent's scoped name. For example, `agents/review/security.md` in a plugin named `my-plugin` loads as `my-plugin:review:security`. Two settings change that name:

* Frontmatter `name`: it replaces only the file name, so `name: audit` in `agents/review/security.md` loads as `my-plugin:review:audit`
* Manifest [`agents`](/docs/en/plugins/manifest-reference#fields) field: a file you list there loads without subfolder names, so `"agents": "./custom/review/security.md"` loads as `my-plugin:security`

#### Frontmatter fields in plugin agents

A plugin agent's frontmatter follows these rules:

* **Supported fields**: `name`, `description`, `model`, `effort`, `maxTurns`, `autoCompactWindow`, `tools`, `disallowedTools`, `skills`, `memory`, `background`, `omitClaudeMd`, `isolation`, `color`, and the `cacheTtl` key of `experimental`. The only valid `isolation` value is `"worktree"`. See [supported frontmatter fields](/docs/en/sub-agents#supported-frontmatter-fields) for what each one does
* **Ignored fields**: `permissionMode`, `hooks`, `mcpServers`, and `initialPrompt`. An agent file can't add hooks or MCP servers on its own, so add those as plugin [hooks](#hooks) and [MCP servers](#mcp-servers) instead
* **A `name` longer than 256 characters**: Claude Code ignores it and names the agent after its file, as it does when the field is missing
* **Frontmatter that doesn't parse**: the agent can still load, with every field ignored. It's then named after the file, and its description reads `Agent from my-plugin plugin`. Run [`claude plugin validate`](/docs/en/plugins/cli-reference#plugin-validate) in your shell to find these files

For what each field does and the precedence rules, see [Subagents](/docs/en/sub-agents#supported-frontmatter-fields).

### Hooks

A [hook](/docs/en/hooks-guide) runs something automatically at a point in Claude Code's lifecycle, such as after every file edit: a shell command, an HTTP request, an MCP tool call, a prompt to a model, or a subagent. Save the plugin's hooks in `hooks/hooks.json` at the plugin root, under a top-level `"hooks"` key, in the same shape as the `hooks` object in `settings.json`. That lets you copy an existing settings hook in unchanged.

This hook runs a bundled script after every `Write` or `Edit`:

```json hooks/hooks.json theme={null}
{
  "hooks": {
    "PostToolUse": [
      {
        "matcher": "Write|Edit",
        "hooks": [
          {
            "type": "command",
            "command": "\"${CLAUDE_PLUGIN_ROOT}/scripts/format.sh\""
          }
        ]
      }
    ]
  }
}
```

Save the script at `scripts/format.sh` and make it executable.

Load the plugin and ask Claude to edit a file. A `PostToolUse` hook that exits 0 shows nothing in the transcript, so confirm it ran with [debug logging](/docs/en/hooks#debug-hooks) or by what the script itself changes.

Hooks in `hooks/hooks.json` and in the `hooks` manifest key both load. For every event and its payload, see [Hook events](/docs/en/hooks#hook-events).

When another enabled plugin has the same name, one of the two registers its `hooks/hooks.json` hooks and the other's are left out. See [Hooks when two enabled plugins share a name](/docs/en/plugins/loading#hooks-when-two-enabled-plugins-share-a-name) for which one, and for the note in `/plugin` that tells you.

To write hooks as JavaScript functions that run inside Claude Code and can draw in its interface, list a module file under a `modules` key in the same `hooks/hooks.json`. A plugin with one is a mod. See [Create a mod](/docs/en/plugins/mods/create).

#### When plugin hooks fire

A plugin's hooks don't wait for one of the plugin's skills or commands to be used. Claude Code registers them when a session loads the plugin, and they fire on their events from then on. To limit when a hook runs, narrow its `matcher`.

If a hook never fires, see [hooks that don't fire](/docs/en/plugins/troubleshooting#failed-to-load-hooks-from-and-hooks-that-dont-fire).

#### Environment, quoting, and matching MCP tools

The hook's environment, the quoting of `${CLAUDE_PLUGIN_ROOT}`, and matchers for the plugin's own MCP tools work as follows:

* **Environment**: every hook process receives `CLAUDE_PLUGIN_ROOT` and `CLAUDE_PLUGIN_DATA` in its environment, plus `CLAUDE_PLUGIN_OPTION_<KEY>` for each [user configuration](#user-configuration) value, so your script can read them from there
* **Quoting**: when `command` has no `args`, it runs through a shell, so wrap the `${CLAUDE_PLUGIN_ROOT}` path in double quotes, as the `hooks/hooks.json` example under [Hooks](#hooks) does, to keep the expanded path one shell word. When you pass `args` instead, each element is passed as one argument with no shell and needs no quoting. See [exec form and shell form](/docs/en/hooks#exec-form-and-shell-form)
* **Matching the plugin's own MCP tools**: a tool from an [MCP server this plugin declares](#mcp-servers) is named `mcp__plugin_<plugin>_<server>__<tool>`, so write that full name in the matcher. A matcher on the server name alone never fires. See [Match MCP tools](/docs/en/hooks#match-mcp-tools)

### MCP servers

An MCP server gives Claude tools from an external system. Declare it in `.mcp.json` at the plugin root, in the same shape as a [project `.mcp.json`](/docs/en/mcp#project-scope). This `.mcp.json` declares one server named `db`:

```json .mcp.json theme={null}
{
  "mcpServers": {
    "db": {
      "command": "node",
      "args": ["${CLAUDE_PLUGIN_ROOT}/server.js"]
    }
  }
}
```

You can also omit the `mcpServers` wrapper and put `db` at the top level of the file.

Load the plugin and run `/mcp` to confirm the server appears as `plugin:my-plugin:db`.

`claude plugin validate` checks `.mcp.json` and reports a server entry that Claude Code would drop at load time as an error. Requires Claude Code v2.1.281 or later.

For where a bad entry shows up at load time, see [MCP servers that don't start](/docs/en/plugins/troubleshooting#invalid-mcp-server-config-for-and-mcp-servers-that-dont-start).

The `mcpServers` manifest key takes an inline server map, a path to a JSON file, or an array of those. When a manifest server has the same name as one in `.mcp.json`, the manifest server replaces it.

#### Reach users on claude.ai and Cowork

A local stdio server, such as the `db` server under [MCP servers](#mcp-servers), runs in Claude Code and in a Cowork session that runs on your machine in the Claude Desktop app, but not on claude.ai. To reach users there too, reference a remote server by its `https://` URL, which claude.ai and Cowork offer to the user as a connector, as [Bundle an MCP connector with its skill](https://claude.com/docs/plugins/build#bundle-an-mcp-connector-with-its-skill) shows.

#### Server names, tool names, and reloads

The server's names, variable substitution, and reload behavior follow these rules:

* **Server name**: `plugin:<plugin>:<server>`, so the `db` server in `my-plugin` is `plugin:my-plugin:db` in `/mcp`. Use the same form to name the server in an [`mcp_tool` hook](/docs/en/hooks#mcp-tool-hook-fields)
* **Tool names**: `mcp__plugin_<plugin>_<server>__<tool>`, so a `query` tool on that `db` server is `mcp__plugin_my-plugin_db__query`. That is the name to use in [permission rules](/docs/en/permissions) and [hook matchers](#hooks)
* **Substitution**: `${CLAUDE_PLUGIN_ROOT}` and the other [path variables](#path-variables-and-persistent-data) are substituted in `command`, `args`, and `env`. No quoting is needed in `args`, because each element is passed as one argument
* **Reload**: when the user runs `/reload-plugins` and [the reload applies](/docs/en/plugins/cli-reference#reloads-that-change-mcp-tools), a server whose configuration is unchanged keeps its connection. A server whose configuration changed reconnects, and one you removed disconnects

#### Include a packaged MCPB server

The `mcpServers` key also accepts a packaged server as an [MCPB file](https://github.com/modelcontextprotocol/mcpb), whose extension is `.mcpb` or the older `.dxt`. Point the key at the file, as a path inside the plugin or an `https://` URL:

```json .claude-plugin/plugin.json theme={null}
{
  "name": "my-plugin",
  "mcpServers": "./servers/db.mcpb"
}
```

The server takes its name from the `name` in the bundle's manifest.

A bundle's own manifest can declare settings the server needs from the user in a `user_config` block. A bundled server with a required setting that has no saved value doesn't start. The `/plugin` **Errors** tab shows `Bundled MCP server "<name>" was not started: it needs configuration`.

Users supply the values in one of two ways:

* **In `/plugin`**: for a plugin from a marketplace, select it on the **Installed** tab and choose **Configure**
* **At install, from the shell**: pass [`--config <server>.<key>=<value>`](/docs/en/plugins/cli-reference#plugin-install) to `claude plugin install`. Requires Claude Code v2.1.285 or later, and works only for a bundle packaged inside the plugin.

For transports and authentication, see [MCP](/docs/en/mcp#plugin-provided-mcp-servers).

### LSP servers

An LSP server gives Claude diagnostics and code navigation for a language. If an [official code intelligence plugin](/docs/en/plugins/code-intelligence) already covers your language, install that instead of writing one. Otherwise declare the server in `.lsp.json` at the plugin root:

```json .lsp.json theme={null}
{
  "gopls": {
    "command": "gopls",
    "args": ["serve"],
    "extensionToLanguage": {
      ".go": "go"
    }
  }
}
```

The file maps each server name directly to its configuration, with no wrapper object around the map. `command` is the binary's name, with its arguments in `args`. `extensionToLanguage` needs at least one extension, each starting with `.`.

An invalid `.lsp.json` file still passes the `claude plugin validate` command. To check the file, load the plugin and open the `/plugin` **Errors** tab. If any entry is invalid, you see `Invalid LSP server config for ".lsp.json"` and Claude Code skips the file.

Your plugin configures the connection but doesn't install the server binary, and each file extension gets one server:

* **Missing binary**: Claude Code starts `command` by name from the user's `PATH`. When the binary isn't there, the server fails to start and `claude --debug` logs `LSP server <name> failed to start`
* **Extension conflicts**: when two enabled servers claim the same extension, the first registered handles those files and the other isn't used for them, whether the servers come from one plugin or two. The `/plugin` **Errors** tab shows the warning `LSP server "<name>" is not used for <ext> files`

The `lspServers` manifest key takes the same map inline, a path to a JSON file, or an array of those, and its servers add to the ones in `.lsp.json`. When a manifest server has the same name as one in `.lsp.json`, the manifest server replaces it.

For `transport`, timeouts, restarts, and the other fields, see [`lspServers`](/docs/en/plugins/manifest-reference#lspservers).

Send log output to stderr, not stdout. Claude Code reads a server's stdout as protocol messages only, and accepts message headers up to 64 KiB and a message body up to 32 MiB.

Claude Code disconnects a server that exceeds either limit or writes non-protocol output to stdout, and counts the disconnect as a crash for `restartOnCrash` and `maxRestarts`. When you run with `--debug`, Claude Code writes an error naming the cause to the debug log.

#### Configure a slow language server

If your language server starts slowly, omit `startupTimeout` from the server's [`.lsp.json` or `lspServers` entry](/docs/en/plugins/manifest-reference#lspservers) and set `requestTimeout` higher than the time it takes to answer the initialize request. If you don't set `requestTimeout`, requests time out after `60000` milliseconds. The result of a slow startup depends on whether you set `startupTimeout`:

* **Unset**: requests wait for the server. If it takes longer than `requestTimeout` to start, Claude's [LSP tool](/docs/en/tools-reference#lsp-tool-behavior) calls return an `is still starting` error right away until it's ready.
* **Set**: if the server doesn't start within `startupTimeout`, the waiting request fails and Claude Code stops the server. Claude Code restarts it on the next request, up to `maxRestarts` times, which is three by default. If the last restart also times out, or if you set `restartOnCrash` to `false`, the server stays stopped until you run `/reload-plugins`.

### Executables

Files in `bin/` at the plugin root are on the `PATH` of the Bash tool's shell while the plugin is enabled, so Claude can run them as bare commands. A command that Claude runs with the [PowerShell tool](/docs/en/tools-reference#powershell-tool) outside the [sandbox](/docs/en/sandboxing) finds them on its `PATH` too, and a sandboxed PowerShell command doesn't. Add an executable script:

```bash bin/hello-plugin theme={null}
#!/bin/bash
echo "hello from my-plugin"
```

Make it executable with `chmod +x bin/hello-plugin` and load the plugin. When you ask Claude to run `hello-plugin`, the Bash tool result shows the script's output.

Plugin `bin/` directories come after the user's own `PATH` entries, so a plugin can't shadow `git`, `ls`, or another system command.

claude.ai and Cowork don't install a plugin that has a top-level `bin/` directory, including one you [distribute through claude.ai organization settings](https://claude.com/docs/plugins/org-sync#keep-executables-out-of-the-top-level-bin-directory).

### Themes and output styles

A plugin can include color themes and output styles. Both appear in the same pickers as the user's own. For either one, setting the manifest key replaces the folder scan.

| Component | Save as | Format | Appears in | Manifest key |
| :- | :- | :- | :- | :- |
| Theme | `themes/<slug>.json` | The [custom theme file](/docs/en/terminal-config#create-a-custom-theme) format users write in `~/.claude/themes/` | `/theme`, under the file's `name` | `experimental.themes` |
| Output style | `output-styles/<name>.md` | The [custom output style](/docs/en/output-styles#create-a-custom-output-style) format, with `name` and `description` frontmatter | `/output-style`, as `<plugin>:<name>` | `outputStyles` |

Plugin themes are read-only, so when a user edits one in `/theme`, the edit is saved as a copy in their own themes directory.

This theme recolors the prompt accent and error text on the dark preset:

```json themes/dracula.json theme={null}
{
  "name": "Dracula",
  "base": "dark",
  "overrides": {
    "claude": "#bd93f9",
    "error": "#ff5555"
  }
}
```

### Channels

A [channel](/docs/en/channels) lets an outside system such as a chat app send messages into a session. In a plugin, a channel is one of the MCP servers plus a `channels` entry that binds to it and can prompt for its own configuration. This manifest binds a channel to a `telegram` server and asks for a bot token:

```json .claude-plugin/plugin.json theme={null}
{
  "name": "my-plugin",
  "mcpServers": {
    "telegram": {
      "command": "node",
      "args": ["${CLAUDE_PLUGIN_ROOT}/server.js"],
      "env": { "BOT_TOKEN": "${user_config.bot_token}" }
    }
  },
  "channels": [
    {
      "server": "telegram",
      "userConfig": {
        "bot_token": {
          "type": "string",
          "title": "Bot token",
          "description": "Telegram bot token",
          "sensitive": true
        }
      }
    }
  ]
}
```

`server` must match a key in `mcpServers`. The per-channel `userConfig` takes the same shape as the [top-level `userConfig` key](#user-configuration).

For what the server must implement and how users enable a channel plugin, see [Package as a plugin](/docs/en/channels-reference#package-as-a-plugin) in the channels reference. For the field table, see [`channels`](/docs/en/plugins/manifest-reference#channels).

### Monitors

A monitor is a shell command that runs in the background for the whole session. What it prints reaches Claude as notifications, so Claude can react to a log or a status change without being asked to watch it. Save the entries in `monitors/monitors.json`:

```json monitors/monitors.json theme={null}
[
  {
    "name": "error-log",
    "command": "tail -F ./logs/error.log",
    "description": "Application error log"
  }
]
```

The command runs in a shell, in the session's current working directory. It runs with your full user permissions and outside the [sandbox](/docs/en/sandboxing).

A monitor's command is limited in where it starts and what it can reference:

* **Interactive sessions**: plugin monitors don't start in non-interactive mode with the `-p` flag
* **Minimum version**: on Amazon Bedrock, Claude Platform on AWS, Google Cloud's Agent Platform, or Microsoft Foundry, or with `DISABLE_TELEMETRY` or `CLAUDE_CODE_DISABLE_NONESSENTIAL_TRAFFIC` set, monitors require Claude Code v2.1.310 or later. The requirement applies when [feature-flag fetching](/docs/en/env-vars#features-that-need-feature-flag-fetching) is off
* **No user configuration**: `command` gets the [path variables](#path-variables-and-persistent-data) and `${ENV_VAR}` from the environment, but never `${user_config.*}`. A monitor that references one doesn't start, and monitor processes don't receive `CLAUDE_PLUGIN_OPTION_<KEY>` either
* **Disabling mid-session**: if you disable a plugin mid-session, Claude Code doesn't stop monitors that are already running. They stop when the session ends

The `experimental.monitors` manifest key takes the same array inline or a path to a JSON file, and is read instead of `monitors/monitors.json`.

For the `when` trigger and the other fields, see [`monitors`](/docs/en/plugins/manifest-reference#monitors).

## Ask the user for configuration values

Declare the values your plugin needs from the user in the `userConfig` manifest key, so users don't edit `settings.json` themselves. Each option appears in a dialog with its `title` as the label and its `description` beneath it.

Set `"sensitive": true` for a token or password. The dialog then masks the input, and the value is stored in [Claude Code's credential store](/docs/en/settings-reference#pluginconfigs) rather than `settings.json`.

This manifest asks for an endpoint and a token:

```json .claude-plugin/plugin.json theme={null}
{
  "name": "my-plugin",
  "userConfig": {
    "api_url": {
      "type": "string",
      "title": "API URL",
      "required": true,
      "description": "Base URL of your team's API"
    },
    "api_token": {
      "type": "string",
      "title": "API token",
      "required": true,
      "description": "Token for your team's API",
      "sensitive": true
    }
  }
}
```

### When the configuration dialog appears

The configuration dialog opens when the user does either of the following in a session:

* Installs the plugin with `/plugin` or `/plugin install`, and an option marked `required` has no `default` value and isn't set yet
* Enables the plugin from the **Installed** tab in `/plugin`, and any option isn't set yet

To open the same dialog at any time, the user runs `/plugin configure <plugin>@<marketplace>`.

After the user installs the plugin from the VS Code extension's [plugins dialog](/docs/en/plugins/install#configure-a-plugin-in-vs-code), a form asks for unset options that are marked `required` and have no `default` value.

The `claude plugin install` shell command never prompts for `userConfig` values. To set values from the shell, pass each one as `--config KEY=VALUE` when you install, or pipe a JSON object to [`claude plugin configure --values-stdin`](/docs/en/plugins/cli-reference#plugin-configure) afterward.

When options remain unset, `claude plugin install` prints a `userConfig options not yet set` line. For the line's exact text, see [The `userConfig` dialog never appears](/docs/en/plugins/troubleshooting#the-userconfig-dialog-never-appears).

For the option fields, where each value is stored, how a component references a saved value, and which fields reject `${user_config.*}`, see [User configuration](/docs/en/plugins/manifest-reference#user-configuration).

## Reference plugin paths and store data

You don't know where your plugin will be installed, so refer to its files and data through these variables rather than fixed paths. They're substituted in skill, command, and agent content, in hook and monitor commands, and in MCP and LSP server configurations. They're also exported to hook, MCP, and LSP processes:

* **`${CLAUDE_PLUGIN_ROOT}`**: the plugin's install directory. Each version has its own [cache directory](/docs/en/plugins/loading#find-plugins-on-disk), so the path changes when the plugin updates. Don't write state there
* **`${CLAUDE_PLUGIN_DATA}`**: a directory that survives updates, for `node_modules`, virtual environments, and caches. It resolves to `~/.claude/plugins/data/<id>/` and is created when first referenced
* **`${CLAUDE_PROJECT_DIR}`**: usually the directory the session started in

In the data directory path, `<id>` is the plugin identifier with every character other than letters, digits, `_`, and `-` replaced by `-`, so `my-plugin@my-marketplace` becomes `my-plugin-my-marketplace`.

On Windows, most substituted paths use forward slashes, as in `C:/Users/you/...`. They keep their native backslashes in an [exec-form hook](/docs/en/hooks#exec-form-and-shell-form) and in a hook that runs through PowerShell, which is the default shell on Windows when Git Bash isn't installed.

### Install dependencies into the data directory

For a marketplace-installed plugin, Claude Code installs eligible [Node.js package dependencies](/docs/en/plugins/loading#node-js-package-dependencies) automatically when it caches the plugin, so you may not need to install them yourself. When you do, this `SessionStart` hook installs `node_modules` into `${CLAUDE_PLUGIN_DATA}` on first run and again after an update changes `package.json`:

```json hooks/hooks.json theme={null}
{
  "hooks": {
    "SessionStart": [
      {
        "hooks": [
          {
            "type": "command",
            "command": "diff -q \"${CLAUDE_PLUGIN_ROOT}/package.json\" \"${CLAUDE_PLUGIN_DATA}/package.json\" >/dev/null 2>&1 || (cd \"${CLAUDE_PLUGIN_DATA}\" && cp \"${CLAUDE_PLUGIN_ROOT}/package.json\" . && npm install) || rm -f \"${CLAUDE_PLUGIN_DATA}/package.json\""
          }
        ]
      }
    ]
  }
}
```

After the first session, `~/.claude/plugins/data/<id>/node_modules` exists. An MCP server can then set `NODE_PATH` to `${CLAUDE_PLUGIN_DATA}/node_modules` in its `env`. For which fields substitute which variable, see [Environment variables](/docs/en/plugins/manifest-reference#environment-variables).

## Next steps

* [Plugin manifest reference](/docs/en/plugins/manifest-reference): `plugin.json` fields, path rules, and the standard layout
* [Test plugins with evals](/docs/en/plugin-evals): check that the components you added change Claude's behavior the way you intend
* [Publish and distribute a plugin](/docs/en/plugins/publish): version the plugin and put it in a marketplace
* [Troubleshoot plugins](/docs/en/plugins/troubleshooting): what to do when a component doesn't load or a hook doesn't fire