# Create a Claude Code plugin
Source: https://code.claude.com/docs/en/plugins/create

Build your first Claude Code plugin from an empty directory, test it without a marketplace, and convert an existing .claude/ setup.

A plugin is a directory of skills, agents, hooks, and MCP servers, plus a `plugin.json` file, called the manifest, that names the plugin. Claude Code loads the directory as one unit, so you can share it with others, install it in several projects, or publish it to a marketplace.

> [!NOTE]
>
> These cases are covered on other pages:
>
> * **Installing someone else's plugin**: see [Install plugins](/docs/en/plugins/install)
> * **Not sure you need a plugin**: see [Decide whether you need a plugin](/docs/en/plugins/overview#decide-whether-you-need-a-plugin) on the overview
> * **Your plugin's users are on claude.ai or in Cowork**: the same folder installs there with a different subset of components. See [Plugin structure and testing](https://claude.com/docs/plugins/build) and the [component support table](https://claude.com/docs/plugins/platform-support#compare-component-support-by-app)

Start from the section that matches what you already have:

* **Nothing yet**: follow [Create your first plugin](#create-your-first-plugin), then [Develop without a marketplace](#develop-without-a-marketplace) and [Test and debug](#test-and-debug).
* **Files under `.claude/` already**: do the first-plugin walkthrough once to learn the layout, then follow [Convert an existing `.claude/` setup](#convert-an-existing-claude-setup).

## Decide when to use a plugin

Skills, agents, hooks, and MCP servers all work standalone in your project or home directory. Keep that standalone setup while it serves one project or only you. Make a plugin when you want to share the setup with others, install it in several projects, or publish versioned releases.

When you move standalone skills, agents, hooks, and MCP config into a plugin, their location and names change:

* **Where the files go**: under the plugin's own directory, called the plugin root, as `skills/`, `agents/`, `hooks/hooks.json`, and `.mcp.json`.
* **How they're named**: plugin skills and agents get the plugin name as a prefix, such as `/my-plugin:hello`, so two plugins can each provide a `hello` skill without colliding.

To move an existing setup into a plugin, see [Convert an existing `.claude/` setup](#convert-an-existing-claude-setup).

## Create your first plugin

In this walkthrough, you create a plugin whose only component is one skill, a greeting, and run it with `--plugin-dir`, which loads a plugin for one session without installing it. A plugin can hold any mix of [components](/docs/en/plugins/components), such as skills, agents, hooks, and MCP servers, and none is required; one skill is the smallest example that shows the layout.

You need Claude Code [installed and signed in](/docs/en/quickstart#step-1-install-claude-code).

Open a terminal in the directory where you want to keep the plugin, such as `~/projects`, and run the commands in these steps from it. You can keep a plugin anywhere, because you pass its path to Claude Code when you start a session.

**1. Create the plugin directory**

Create the plugin directory, with a `.claude-plugin/` folder inside it to hold the manifest:

```bash theme={null}
mkdir -p my-first-plugin/.claude-plugin
```

**2. Write the manifest**

The [manifest](/docs/en/plugins/manifest-reference) is a JSON file named `plugin.json` that tells Claude Code the plugin's name and describes it. Save this one as `my-first-plugin/.claude-plugin/plugin.json`:

```json my-first-plugin/.claude-plugin/plugin.json theme={null}
{
  "name": "my-first-plugin",
  "description": "A greeting plugin to learn the basics",
  "version": "1.0.0",
  "author": {
    "name": "Your Name"
  }
}
```

The four fields do this:

* **`name`**: required. It identifies the plugin and becomes the prefix on every skill and agent the plugin provides. Don't put spaces in it.
* **`description`**: the text users see for the plugin in `/plugin`.
* **`version`**: optional. Setting it keeps users on that version until you change it; [Release a new version](/docs/en/plugins/host-marketplace#release-a-new-version) says when to set or omit it.
* **`author`**: who to credit. `name` is required inside it; `email` and `url` are optional.

Other fields are on the [manifest reference](/docs/en/plugins/manifest-reference#fields).

Only `plugin.json` goes inside `.claude-plugin/`. The skill you add next goes directly under `my-first-plugin/`, next to that folder.

**3. Add a skill**

This plugin's one component is a skill. Each skill is a directory under `skills/` that contains a `SKILL.md` file. Create the skill's directory:

```bash theme={null}
mkdir -p my-first-plugin/skills/hello
```

Then create `my-first-plugin/skills/hello/SKILL.md` with this content:

```markdown my-first-plugin/skills/hello/SKILL.md theme={null}
---
name: hello
description: Greet the user with a friendly message
disable-model-invocation: true
---

Greet the user warmly and ask how you can help them today.
```

The `disable-model-invocation: true` line means Claude doesn't run the skill on its own. Remove that line from a skill you want Claude to run on its own. The skill's command combines the plugin name and the skill's name, so you run this one as `/my-first-plugin:hello`. For the other frontmatter fields, see the [skill frontmatter reference](/docs/en/skills#frontmatter-reference).

**4. Validate the plugin**

Check the manifest and the skill's frontmatter before you run anything:

```bash theme={null}
claude plugin validate ./my-first-plugin
```

The command prints the manifest path it checked and `✔ Validation passed`. If it prints `✘ Validation failed` instead, fix the errors it lists and run it again. For fixes to some messages, see [`claude plugin validate` reports errors](/docs/en/plugins/troubleshooting#claude-plugin-validate-reports-errors).

**5. Run Claude Code with the plugin**

Start a session with the plugin loaded:

```bash theme={null}
claude --plugin-dir ./my-first-plugin
```

Once Claude Code starts, run the skill:

```text theme={null}
/my-first-plugin:hello
```

Claude replies with a greeting.

The plugin loads only in sessions you start with `--plugin-dir`. To keep working on it without the flag, or to test a `.zip` build, see [Develop without a marketplace](#develop-without-a-marketplace).

To have Claude scaffold and check a larger plugin with you, [install](/docs/en/plugins/install#install-a-plugin) Anthropic's `plugin-dev` plugin from the `claude-plugins-official` marketplace, which adds skills and agents for writing components such as skills, hooks, and MCP servers and for validating the finished plugin. Once it's installed, run `/plugin-dev:create-plugin` followed by a description of the plugin you want, and Claude walks you through designing, creating, and validating it.

### Share your plugin

A plugin you built with [Create your first plugin](#create-your-first-plugin) exists only on your machine. When it's ready for other people, there are three ways to get it to them:

* **Send it to a few people directly**: give them the plugin's directory or a `.zip` of it, and nothing needs to be published. See [Share a plugin without a marketplace](/docs/en/plugins/publish#share-a-plugin-without-a-marketplace).
* **List it in your own marketplace**: teammates add your marketplace once and install the plugin by name, and they receive your updates. See [Publish through your own marketplace](/docs/en/plugins/publish#publish-through-your-own-marketplace).
* **Submit it to Anthropic's directory**: after it passes review, people can add it on claude.ai and in Cowork, and it reaches Claude Code through their account. See [Submit to Anthropic's directory](/docs/en/plugins/publish#submit-to-anthropics-directory).

### Plugin layout

Each kind of [component](/docs/en/plugins/components), such as skills, agents, hooks, and MCP servers, goes in a fixed directory under the plugin root, which is the directory you pass to `--plugin-dir`. Add only the directories you use. To click through a complete plugin directory and read what each file does, open the [plugin explorer](/docs/en/plugins/components#explore-the-plugin-directory).

The table lists the directories most plugins start with, and the [full layout](/docs/en/plugins/manifest-reference#standard-layout) lists the rest.

| Location | Contents |
| :- | :- |
| `.claude-plugin/plugin.json` | The manifest. When you load a plugin with `--plugin-dir` and it has no manifest, Claude Code names the plugin after its directory |
| `skills/` | One `<name>/SKILL.md` directory per skill |
| `commands/` | Flat Markdown files, the older form of skills. Use `skills/` for new plugins |
| `agents/` | One Markdown file per subagent |
| `hooks/hooks.json` | Hook configuration: a top-level `"hooks"` key whose value has the same shape as `hooks` in a settings file |
| `.mcp.json` | MCP server definitions |

> [!WARNING]
>
> Only `plugin.json` goes inside `.claude-plugin/`. Components saved there don't load.
>
> The plugin root is the plugin's own directory, not `~/.claude/` itself. A `.mcp.json` saved at `~/.claude/.mcp.json` doesn't load.

## Develop without a marketplace

You don't need a [marketplace](/docs/en/plugins/overview#get-plugins-from-a-marketplace) to run a plugin you're writing. Load it directly from disk or a URL instead:

* [`--plugin-dir`](#load-a-directory-or-archive-for-one-session): loads a directory or `.zip` archive for one session.
* [`--plugin-url`](#fetch-an-archive-from-a-url-for-one-session): fetches a `.zip` archive from a URL for one session.
* [`claude plugin init`](#scaffold-a-plugin-that-loads-every-session): scaffolds a plugin under `~/.claude/skills/` that loads across sessions.

If two plugins loaded in different ways share a name, see [Name conflicts](/docs/en/plugins/loading#name-conflicts) for which one Claude Code keeps.

### Load a plugin for one session

You can load a plugin for a single session in three ways:

* From a directory or `.zip` archive on disk with `--plugin-dir`
* From a URL with `--plugin-url`
* From an environment variable when you can't add a flag

When you edit the plugin's files during the session, run `/reload-plugins` to load the changes.

#### Load a plugin from a directory or `.zip`

When you start `claude` from your shell, pass `--plugin-dir` with the plugin's root directory or a `.zip` archive of it. Repeat the flag to load several plugins:

```bash theme={null}
claude --plugin-dir ./my-first-plugin --plugin-dir ./other-plugin.zip
```

#### Load a folder of plugins

To load several plugins from one place, pass a folder that holds them, such as `--plugin-dir ./plugins`. Loading a folder of plugins requires Claude Code v2.1.265 or later.

If the folder has no `.claude-plugin/` directory and no plugin components at its top level, Claude Code treats it as a folder of plugins. Each immediate subfolder that has a `.claude-plugin/plugin.json` manifest and no leading `.` in its name then loads as a separate plugin. Everything else in the folder is skipped without an error. If a plugin doesn't load, check its subfolder's name and manifest.

You can also pass a folder that keeps a `.claude-plugin/marketplace.json` beside its plugin folders. As long as that `.claude-plugin/` directory holds no `plugin.json`, the plugin folders still load. Nothing is installed or enabled from the marketplace file, because Claude Code doesn't read it. Loading plugins from such a folder requires Claude Code v2.1.281 or later.

In an interactive session, you can also add and remove plugins in the folder after startup:

* A subfolder you add loads as a new plugin once its manifest exists, unless its name starts with `.`.
* When you remove a subfolder, its plugin unloads.

A message appears in the session for each of these changes. If loading or unloading a plugin mid-conversation would [invalidate the prompt cache](/docs/en/prompt-caching#enabling-or-disabling-a-plugin), the change is held instead, and the message tells you to run `/reload-plugins` to apply it.

#### Load a plugin from a URL

When you start `claude` from your shell, pass `--plugin-url` with the address of a `.zip` archive, such as a build artifact your CI publishes:

```bash theme={null}
claude --plugin-url https://example.com/my-first-plugin.zip
```

Claude Code downloads the archive at startup. To load several, repeat the flag or pass the URLs space-separated in one quoted argument.

Point the flag only at archives you control or trust.

If Claude Code can't fetch the archive, or the archive is invalid, it starts without the plugin and records a plugin load error that you can review in the `/plugin` manager's **Errors** tab.

#### Load plugins from an environment variable

To load plugins in a session where you can't add the `--plugin-dir` flag, list their absolute paths in the [`CLAUDE_CODE_PLUGIN_DIRS`](/docs/en/env-vars#variables) environment variable instead. Claude Code loads each path as it loads a `--plugin-dir` path. These plugins load in addition to any you pass with `--plugin-dir`. [Project and local settings can't set this variable](/docs/en/settings-reference#variables-claude-code-ignores-in-env). `CLAUDE_CODE_PLUGIN_DIRS` requires Claude Code v2.1.280 or later.

Managed settings can turn off `--plugin-dir` and `CLAUDE_CODE_PLUGIN_DIRS`. See [Flags that load a plugin for one session](/docs/en/plugins/cli-reference#flags-that-load-a-plugin-for-one-session). To test a plugin together with a plugin it depends on, see [Test a plugin and its dependency locally](/docs/en/plugins/dependencies#test-a-plugin-and-its-dependency-locally).

### Make a plugin load in every session

Your personal skills directory is `~/.claude/skills/`, and a folder there that contains a `.claude-plugin/plugin.json` is a skills-directory plugin. Unless your administrator has [blocked skills-directory plugins](/docs/en/plugins/loading#skills-directory-plugins-blocked-by-managed-settings), Claude Code loads each one when a session starts, with no flag and no install step. `claude plugin init` scaffolds one for you.

#### Scaffold the plugin with `claude plugin init`

`claude plugin init` writes a starter plugin under `~/.claude/skills/`. Scaffold one from your shell:

```bash theme={null}
claude plugin init my-tool
```

The command creates `~/.claude/skills/my-tool/` with a `.claude-plugin/plugin.json` and a root `SKILL.md`. It prints `✔ Created plugin "my-tool" at ~/.claude/skills/my-tool` followed by `It will auto-load next session as my-tool@skills-dir. Run /reload-plugins to load it now.`

Pass `--with skills` to have `claude plugin init` scaffold a skill under `skills/` for you. The other `--with` values are on the [plugin commands reference](/docs/en/plugins/cli-reference#plugin-init).

#### Name the plugin's skills

The root skill at `~/.claude/skills/my-tool/SKILL.md` is also a personal skill, so you invoke it as `/my-tool`, not `/my-tool:my-tool`. Skills you add under `skills/` inside the plugin get the plugin-name prefix, such as `/my-tool:example`.

#### Stop loading the plugin

To stop loading a scaffolded plugin, delete its directory, or run `claude plugin disable my-tool@skills-dir` in your shell with the `my-tool@skills-dir` name that `claude plugin init` printed. In the ID `my-tool@skills-dir`, `skills-dir` stands where a marketplace name would, because the plugin loads from your skills directory rather than from a marketplace.

#### Share the plugin through a repository

`claude plugin init` writes the plugin to your personal skills directory at `~/.claude/skills/`, which all your projects on this machine share. To make a plugin load for everyone in one repository, create the same layout yourself at `<project>/.claude/skills/<name>/`, including its `.claude-plugin/plugin.json`. See [Plugins shared through a repository](/docs/en/plugins/loading#plugins-shared-through-a-repository) for the conditions under which Claude Code loads it.

## Test and debug

When a change to your plugin doesn't show up, work through these checks in order. Each one tells you what Claude Code did with the plugin:

1. In your shell, run `claude plugin validate <path>`. It checks the manifest and the frontmatter of every skill, agent, and command file, and exits `0` on `Validation passed`. Add `--strict` to fail on warnings too. Exit codes and directory handling are on the [plugin commands reference](/docs/en/plugins/cli-reference#plugin-validate).
2. In the running session, run `/reload-plugins` to apply edits you made on disk. It prints one `Reloaded:` line with counts. Then confirm a skill loaded by typing its `/plugin-name:skill` command, or by finding the plugin in the `/plugin` **Installed** tab.
3. In the same session, run `/plugin`. The **Installed** tab lists your plugin and, in the plugin's details, the components Claude Code found. The **Errors** tab lists what failed to load and why, such as a path in your manifest that doesn't exist.
4. Back in your shell, run `claude plugin list`. It prints session-only and skills-directory plugins in their own sections with `Status: ✔ loaded` or the load error. To include the plugin you're developing, pass `--plugin-dir` with its path before `plugin list`.
5. If your plugin is in a skills directory and `claude plugin list` doesn't print it, with no error there or in `/plugin`, see [Skills-directory plugins blocked by managed settings](/docs/en/plugins/loading#skills-directory-plugins-blocked-by-managed-settings).

To check an MCP server, run `/mcp` in the session to see the server's status. When the server is healthy, `/mcp` lists it as connected. If it isn't, see [MCP servers that don't start](/docs/en/plugins/troubleshooting#invalid-mcp-server-config-for-and-mcp-servers-that-dont-start).

To check a hook, turn on debug logging as [Debug hooks](/docs/en/hooks#debug-hooks) describes and trigger the event it matches. For example, ask Claude to edit a file to trigger a `PostToolUse` hook. Then read the debug log.

The next sections cover the failures you're most likely to hit while developing, and the [troubleshooting page](/docs/en/plugins/troubleshooting#build-a-plugin) has the full entry for each.

### A component path isn't found

The **Errors** tab of `/plugin` shows `<component> path not found: <path>`, for example `commands path not found`. A component path in your manifest, such as `commands`, `skills`, `agents`, or `hooks`, points at nothing. Fix the path or create the directory, then run `/reload-plugins` in the session. See [`commands path not found`](/docs/en/plugins/troubleshooting#commands-path-not-found).

### `--plugin-dir` at a marketplace root doesn't load the plugins under `plugins/`

`--plugin-dir` takes the plugin's root directory, the one that contains `.claude-plugin/plugin.json` and the component directories such as `skills/`. If you point it at a marketplace root instead, Claude Code doesn't read `marketplace.json`, so a plugin under `plugins/` doesn't load, and you see no error. Point the flag at one plugin's folder, or add the marketplace. See [the troubleshooting entry](/docs/en/plugins/troubleshooting#plugin-dir-loads-a-plugin-with-no-components).

### The plugin loads but its skills are missing

The `skills/` directory is inside `.claude-plugin/`, or a `skills` entry in the manifest points at a file. Move `skills/` to the plugin root, point each `skills` entry at a directory that contains `SKILL.md`, and run `/reload-plugins` in the session. See [Plugin loads but its skills are missing](/docs/en/plugins/troubleshooting#plugin-loads-but-its-skills-are-missing).

### The `userConfig` dialog never appears

When you load your plugin with `--plugin-dir` or run `claude plugin install` in the shell, the dialog for its [`userConfig`](/docs/en/plugins/components#user-configuration) options doesn't open. With the plugin loaded, run `/plugin configure <plugin-name>` in the session to open the dialog. See [troubleshooting for the `userConfig` dialog](/docs/en/plugins/troubleshooting#the-userconfig-dialog-never-appears).

### Check that the plugin changes Claude's behavior

A plugin that loads without errors can still fail to steer Claude the way you intend. `claude plugin eval`, which you run in your shell, runs your test cases with and without the plugin and scores the difference. See [Test plugins with evals](/docs/en/plugin-evals), starting with [Create your first eval suite](/docs/en/plugin-evals#create-your-first-eval-suite).

## Convert an existing `.claude/` setup

If you already have skills, agents, or hooks under a project's `.claude/` directory, you can move them into a plugin without rewriting them.

Run the commands in these steps from the project root, which is the directory that contains `.claude/`, because the `cp` paths are relative to it.

**1. Create the plugin structure**

Create the plugin directory and its `.claude-plugin/` folder alongside `.claude/`. You can move the plugin anywhere afterwards.

```bash theme={null}
mkdir -p my-plugin/.claude-plugin
```

Create `my-plugin/.claude-plugin/plugin.json`:

```json my-plugin/.claude-plugin/plugin.json theme={null}
{
  "name": "my-plugin",
  "description": "Migrated from standalone configuration",
  "version": "1.0.0"
}
```

**2. Copy your existing files**

Copy each configuration directory you have to the plugin root, and skip the command for any directory you don't have.

```bash theme={null}
cp -r .claude/commands my-plugin/
```

```bash theme={null}
cp -r .claude/agents my-plugin/
```

```bash theme={null}
cp -r .claude/skills my-plugin/
```

Run `ls -a my-plugin` to confirm that each directory you copied appears next to `.claude-plugin`.

**3. Move your hooks**

If you have hooks in `.claude/settings.json` or `.claude/settings.local.json`, create a hooks directory:

```bash theme={null}
mkdir -p my-plugin/hooks
```

Create `my-plugin/hooks/hooks.json` and copy the `hooks` object from your settings file into it. The format is the same.

This example shows the shape with one hook that runs a linter on each file Claude writes or edits. Replace the example with your own `hooks` object.

```json my-plugin/hooks/hooks.json theme={null}
{
  "hooks": {
    "PostToolUse": [
      {
        "matcher": "Write|Edit",
        "hooks": [{ "type": "command", "command": "f=$(jq -r '.tool_input.file_path') && npm run lint:fix -- \"$f\"" }]
      }
    ]
  }
}
```

**4. Test the migrated plugin**

Load the plugin for a session:

```bash theme={null}
claude --plugin-dir ./my-plugin
```

Check each component under its new name:

* **Skills**: run `/my-plugin:deploy` for a skill that was `/deploy`.
* **Subagents**: ask Claude to use the `my-plugin:reviewer` agent for an agent that was `reviewer`.
* **Hooks**: trigger the event each hook matches.

If something is missing, work through [Test and debug](#test-and-debug).

While the originals are still under `.claude/`, they stay loaded alongside the plugin's copies:

* **Skills and agents**: the plugin's skills and agents carry the `my-plugin:` prefix. `/deploy` and `/my-plugin:deploy` both work, and Claude sees `reviewer` and `my-plugin:reviewer` as two subagents.
* **Hooks**: hooks have no prefix, so a hook that is in both your settings file and `hooks/hooks.json` runs twice each time its event fires.

To remove these duplicates, wait until the plugin loads [without the `--plugin-dir` flag](#load-a-plugin-for-everyone-in-one-repository), then clean up the originals:

* **Keep**: agent files in `.claude/agents/` that set `permissionMode`, `hooks`, `mcpServers`, or `initialPrompt`, because [plugin agents ignore those fields](/docs/en/plugins/components#frontmatter-fields-in-plugin-agents)
* **Delete**: the other skill, agent, and command files in `.claude/` that you copied into the plugin, and the `hooks` object in your settings file

Skip the cleanup if you also work where [a repository plugin doesn't load](/docs/en/plugins/loading#check-why-a-repository-plugin-didnt-load), such as a `claude -p` run in a CI checkout that was never trusted.

## Next steps

* [Plugin components](/docs/en/plugins/components): add agents, hooks, MCP servers, LSP servers, and user configuration to your plugin
* [Test plugins with evals](/docs/en/plugin-evals): write eval cases and run them with `claude plugin eval` to check how reliably the plugin guides Claude's behavior
* [Publish a plugin](/docs/en/plugins/publish): version it, put it in a marketplace, and submit it for review
* [Plugin structure and testing](https://claude.com/docs/plugins/build): the same plugin folder installs on claude.ai and in Cowork. Some components are Claude Code-only, and the [component support table](https://claude.com/docs/plugins/platform-support#compare-component-support-by-app) lists which load on each surface
* [Plugin manifest reference](/docs/en/plugins/manifest-reference): every `plugin.json` field, path rule, and directory
* [Skills](/docs/en/skills): write the skills your plugin provides
* [Anthropic's plugins in the claude-plugins-official repository](https://github.com/anthropics/claude-plugins-official/tree/main/plugins): complete worked examples of the layout on this page, such as `feature-dev` and `code-review`