# Create a marketplace
Source: https://code.claude.com/docs/en/plugins/create-marketplace

Build a plugin marketplace from a marketplace.json file and test it locally before you host it.

A plugin marketplace is a directory or repository with a `.claude-plugin/marketplace.json` file that lists your plugins and where to fetch each one. You push the directory to a git host, and anyone with access registers it in Claude Code with one command and installs your plugins from it.

Create your own marketplace when you want a group you choose, such as your team or your organization, to install your plugins and keep receiving your updates from a catalog you control. The repository can be private, it can list as many plugins as you like, and an administrator can [require it on every machine](/docs/en/plugins/org).

> [!NOTE]
>
> These cases are covered on other pages:
>
> * **Sharing one plugin with a few people**: send them the plugin's directory or a `.zip` of it. See [Share a plugin without a marketplace](/docs/en/plugins/publish#share-a-plugin-without-a-marketplace).
> * **Offering a plugin to everyone**: submit it to Anthropic's directory. See [Submit to Anthropic's directory](/docs/en/plugins/publish#submit-to-anthropics-directory).
> * **Using a plugin yourself**: load it with `--plugin-dir` or save it in your skills directory. See [Develop without a marketplace](/docs/en/plugins/create#develop-without-a-marketplace).

Start with [Create a marketplace](#create-a-marketplace) to build one on your own machine and install a plugin from it, then [add more plugin entries](#add-plugin-entries).

## Create a marketplace

The following steps create a marketplace on your machine, add a plugin to it, register it in Claude Code, and install the plugin from it. That is the whole loop, and it's the same loop your users go through once you host the marketplace somewhere they can reach. Run every command in your shell, from the directory where you want `my-marketplace/` created.

You need a plugin to list. The example uses `my-first-plugin` from [Create your first plugin](/docs/en/plugins/create#create-your-first-plugin), a plugin with one skill that you run as `/my-first-plugin:hello`; build it first if you don't have a plugin yet. To use a plugin of your own instead, substitute its directory and its `name` wherever the steps say `my-first-plugin`. For what a plugin directory can contain, see the [plugin directory explorer](/docs/en/plugins/components#explore-the-plugin-directory).

**1. Set up the marketplace directory**

A marketplace is a directory with a `.claude-plugin/marketplace.json` file, plus the plugins it lists. Create the marketplace directory and its `.claude-plugin/` folder, then copy your plugin in under `plugins/`:

```bash theme={null}
mkdir -p my-marketplace/.claude-plugin my-marketplace/plugins
cp -r my-first-plugin my-marketplace/plugins/
```

Check that the plugin is valid where it now sits, so that any later error is about the marketplace and not the plugin:

```bash theme={null}
claude plugin validate ./my-marketplace/plugins/my-first-plugin
```

The last line of the output reads `✔ Validation passed`.

**2. Create the marketplace file**

Save `marketplace.json` at `my-marketplace/.claude-plugin/marketplace.json`. The file requires a `name`, an `owner`, and a `plugins` array.

Each object in `plugins` is a plugin entry and needs a `name` and a `source`. Write the entry's `source` as a path from the marketplace root. The root is `my-marketplace/`, the directory that contains `.claude-plugin/`.

```json my-marketplace/.claude-plugin/marketplace.json theme={null}
{
  "name": "my-marketplace",
  "description": "Plugins for my team",
  "owner": {
    "name": "Your Name"
  },
  "plugins": [
    {
      "name": "my-first-plugin",
      "source": "./plugins/my-first-plugin",
      "description": "A greeting plugin to learn the basics"
    }
  ]
}
```

**3. Validate the marketplace**

Run `claude plugin validate` on the marketplace directory to check the JSON syntax, the required fields, and each plugin entry in its `.claude-plugin/marketplace.json`.

```bash theme={null}
claude plugin validate ./my-marketplace
```

For the file as written in step 2, the last line of the output reads `✔ Validation passed`.

**4. Add the marketplace and install the plugin**

Register the directory as a marketplace.

```bash theme={null}
claude plugin marketplace add ./my-marketplace
```

In a terminal, the command prints `✔ Added marketplace: my-marketplace (declared in user settings)`, which means the marketplace is recorded in your user settings file.

Install the plugin. The install id is the entry's `name`, an `@`, and the marketplace `name`.

```bash theme={null}
claude plugin install my-first-plugin@my-marketplace
```

In a terminal, the command prints `✔ Installed plugin: my-first-plugin@my-marketplace (scope: user)`.

To add the marketplace and install the plugin from a session, see [Install and manage plugins](/docs/en/plugins/install).

**5. Confirm the plugin loaded**

List installed plugins.

```bash theme={null}
claude plugin list
```

The output lists `my-first-plugin@my-marketplace` with `Status: ✔ enabled`.

To see what the plugin loaded, show its details.

```bash theme={null}
claude plugin details my-first-plugin
```

The `Component inventory` section reads `Skills (1)  hello`.

To run the skill, start a session and enter `/my-first-plugin:hello`. Claude greets you. The command has the plugin's name as a prefix, as every plugin skill's name does.

## Add plugin entries

Every plugin you distribute is one object in the `plugins` array of `marketplace.json`. To add a second plugin, add a second object. These fields cover most entries:

* `name`: the identifier that your users type before `@` when they install. [Plugin entries](/docs/en/plugins/marketplace-reference#plugin-entries) gives the characters a name can use.
* `source`: where Claude Code fetches the plugin from. Write a relative path string for a plugin inside the marketplace directory, as in [the walkthrough](#create-a-marketplace), or a source object for a plugin outside it. See [Choose a plugin source](#choose-a-plugin-source).
* `description`: the line that your users see next to the plugin when they browse your marketplace in `/plugin`.

For the full field list, see [Plugin entries](/docs/en/plugins/marketplace-reference#plugin-entries), which also covers the [`plugin.json`](/docs/en/plugins/manifest-reference) fields an entry can set and when they apply.

## Rules for plugin entries

Most failed installs from a new marketplace come from a relative path written from the wrong directory, or from an entry name that differs from the `name` in the plugin's `plugin.json`.

### Write relative paths from the marketplace root

The marketplace root is the directory that contains `.claude-plugin/`. In [the walkthrough](#create-a-marketplace), that's `my-marketplace/`, so the entry's `source` is `"./plugins/my-first-plugin"`. The path doesn't start inside `.claude-plugin/`, so don't use `..` to leave it.

A path with `..` and a path to a missing directory fail at different commands:

* **A path with `..`**: `claude plugin validate` reports the entry as invalid. The message begins `Path contains "..": ./../plugins/my-first-plugin`.
* **A path to a directory that doesn't exist**: `claude plugin validate` passes. `claude plugin install` fails with `Source path does not exist: <path>`, and `<path>` is the absolute location Claude Code checked.

### Keep the entry name and the manifest name the same

A marketplace plugin has an entry `name` in `marketplace.json` and a `name` in its own `plugin.json`, called the manifest name. Each name appears in different places:

* **Entry name**: the install id, `<entry-name>@<marketplace>`. It's what your users type to install, what `claude plugin list` shows, and the key that Claude Code writes under [`enabledPlugins`](/docs/en/settings-reference#enabledplugins) in their settings file.
* **Manifest name**: the prefix on the plugin's skills, and the name `claude plugin details` takes.

When the two names differ and someone installs by the manifest name, Claude Code reports `Plugin "<manifest-name>" not found in marketplace "<marketplace>"`. Keep the two names the same. For more on how Claude Code uses the two names, see [Plugin loading reference](/docs/en/plugins/loading#find-where-a-plugin-came-from).

### Keep unused submodules out of the clone

When someone adds your marketplace, Claude Code clones the repository and fetches only the git submodules that hold plugin files. Requires Claude Code v2.1.295 or later.

You decide which submodules Claude Code fetches by where you put each plugin:

* **A plugin in a subdirectory**: Claude Code fetches the submodules inside the plugin's directory and a submodule that contains it. Put a submodule your plugin needs inside the plugin's directory, and keep one it doesn't need outside
* **A plugin at the marketplace root**: Claude Code fetches every submodule in the repository as soon as one of the plugin's files refers to a path inside any of them. If your repository has a large submodule that only your build uses, move the plugin into a subdirectory

If a plugin at the root runs a file from a submodule, write the file's path out in the plugin's hook or server configuration, such as `${CLAUDE_PLUGIN_ROOT}/vendor/tool/run.sh`. Claude Code reads those paths to find out whether the plugin needs the submodules. It can't see a path that a script builds while it runs.

For the full rule, see [Git submodules in the marketplace repository](/docs/en/plugins/marketplace-reference#git-submodules-in-the-marketplace-repository).

## Choose a plugin source

Each plugin entry in `marketplace.json` has a `source` that tells Claude Code where to fetch that one plugin. Pick the source by where the plugin's files are stored. The table lists the sources most marketplace owners use.

| Source | Use it when | Minimal `source` value |
| :- | :- | :- |
| Relative path | The plugin's files are inside the marketplace directory itself | `"./plugins/my-first-plugin"` |
| `github` | The plugin is a GitHub repository of its own | `{ "source": "github", "repo": "your-org/my-first-plugin" }` |
| `git-subdir` | The plugin is a subdirectory of some other repository, such as a monorepo | `{ "source": "git-subdir", "url": "your-org/monorepo", "path": "tools/my-first-plugin" }` |

In a `git-subdir` source, `url` takes a git URL or an `owner/repo` GitHub shorthand.

A plugin can also come from one of these source types:

* `url`: a git repository by URL, on any host
* `archive`: a zip file downloaded over HTTPS
* `npm`: an npm package
* `command`: a directory produced by running a command on the machine where the plugin is installed

For the fields of every source type, and for pinning a git-based source to a `ref` or `sha`, see [Plugin sources](/docs/en/plugins/marketplace-reference#plugin-sources).

## Validate and test

As you add plugins, run `claude plugin validate ./my-marketplace` in your shell after every edit, and install from the marketplace on your own machine before you share it. Validation and installation catch different problems.

### Problems that validation reports

`claude plugin validate` reads only files inside the marketplace directory. It reports:

* JSON syntax errors, as `json: Invalid JSON syntax: <reason>`
* Missing required fields, such as `owner: Invalid input`
* A marketplace or plugin name that breaks the naming rules in the [marketplace reference](/docs/en/plugins/marketplace-reference#top-level-fields)
* A relative `source` that contains `..`
* Unknown fields at the top level or in a plugin entry, as warnings
* Problems in the `plugin.json` of each relative-path plugin, as `plugins[N] plugin.json → <field>: <message>`

To look up a message, see [Validation messages](/docs/en/plugins/marketplace-reference#validation-messages). For flags and exit codes, see [`plugin validate`](/docs/en/plugins/cli-reference#plugin-validate).

### Problems that surface when you add or install

A marketplace can pass `claude plugin validate` and still fail when you add it or install from it:

* **When you add the marketplace**: the exact [official marketplace names](/docs/en/plugins/marketplace-reference#reserved-names), such as `claude-plugins-official`, pass validation. When you add a marketplace with one of those names, Claude Code refuses it with a message that starts `The name '<name>' is reserved for official Anthropic marketplaces`.
* **When you install a plugin**:
  * Claude Code first fetches a `github`, `git-subdir`, or other remote source when you install the plugin, so a wrong `repo` or `path` appears then.
  * A relative `source` whose directory doesn't exist also fails at install, with `Source path does not exist: <path>`.

### Test an edit to a plugin

In [the walkthrough](#create-a-marketplace), you added `my-marketplace` from a local directory with a relative-path `source`. With that setup, Claude Code reads the plugin's files directly from `my-marketplace/plugins/`. Your edits take effect at the next session start or when you run `/reload-plugins` in a session, with no change to the plugin's `version`.

If you host your marketplace in a git repository or at a URL, users who install from it get a copy in the plugin cache. For how they receive a new version, see [Keep users up to date](/docs/en/plugins/host-marketplace#keep-users-up-to-date).

### Remove the marketplace to start over

To remove everything and start over, run `claude plugin marketplace remove my-marketplace` in your shell. The command removes the marketplace and uninstalls its plugins.

## Host your marketplace

Once you can install a plugin from the marketplace on your own machine, as in [Create a marketplace](#create-a-marketplace), push the marketplace directory to a git host. Before you push, give the marketplace a top-level `name` that other authors are unlikely to pick, because a user [can't have two marketplaces with the same name](/docs/en/plugins/marketplace-reference#marketplace-file).

Your teammates then run `claude plugin marketplace add <owner>/<repo>` in their shell for a GitHub repository, or the same command with the repository URL. They then install a plugin by name as in [the walkthrough](#create-a-marketplace).

For private-repository access, updates, versioning, and renaming or removing entries, see [Host and maintain a marketplace](/docs/en/plugins/host-marketplace).

## Next steps

* [Host and maintain a marketplace](/docs/en/plugins/host-marketplace): pick a host, keep users up to date, and rename or remove plugins safely
* [Marketplace reference](/docs/en/plugins/marketplace-reference): `marketplace.json` fields and source types
* [Manage plugins for your organization](/docs/en/plugins/org): require your marketplace and its plugins on every machine
* [Suggest plugins by relevance](/docs/en/plugins/relevance): have Claude Code suggest a plugin from your marketplace when a session matches