# Plugin dependencies
Source: https://code.claude.com/docs/en/plugins/dependencies

Declare the plugins your plugin depends on, with version ranges such as ^1.2, and see how Claude Code installs, resolves, and prunes them.

A plugin dependency is another plugin that your plugin relies on, such as one whose MCP server or skill it calls. For each dependency, you can declare a version constraint, a semantic-version range such as `^2.0` or `~2.1.0` that you've tested against.

This page is for plugin authors who declare dependencies in `plugin.json` and for marketplace maintainers who tag releases.

> [!NOTE]
>
> These cases are covered on other pages:
>
> * **Installing a plugin that has dependencies**: see [Manage installed plugins](/docs/en/plugins/install#manage-installed-plugins)
> * **Reading a dependency error**: see [Dependency errors](/docs/en/plugins/troubleshooting#dependency-errors)
> * **Declaring the npm and Bun packages that your plugin's own code needs**: see [Node.js package dependencies](/docs/en/plugins/loading#node-js-package-dependencies)

To add a constraint, start at [Declare a dependency with a version constraint](#declare-a-dependency-with-a-version-constraint). If you maintain a plugin that others depend on, [tag your releases](#tag-plugin-releases-for-version-resolution) so their constraints can resolve.

## Declare dependencies

Without a version constraint, your plugin accepts any new release of a dependency. If that release renames an MCP tool your plugin calls, your plugin breaks for everyone who updates.

With a constraint such as `~2.1.0` on a dependency from a git-backed source, users who have your plugin installed keep receiving `2.1.x` patches of the dependency and never move to `2.2`. To upgrade on your own schedule, test against a newer release and then publish a new version of your plugin with a wider constraint.

### Declare a dependency with a version constraint

List dependencies in the `dependencies` array of your plugin's `.claude-plugin/plugin.json`. The following manifest declares one unversioned dependency and one constrained dependency:

```json .claude-plugin/plugin.json theme={null}
{
  "name": "deploy-kit",
  "version": "3.1.0",
  "dependencies": [
    "audit-logger",
    { "name": "secrets-vault", "version": "~2.1.0" }
  ]
}
```

An entry can be a string: the plugin name alone, such as `"audit-logger"` in this manifest, or `"name@marketplace"` to resolve it in another marketplace. With a bare string, your plugin accepts any version of the dependency.

To set a version constraint, use an object with these fields, each a string:

| Field | Description |
| :- | :- |
| `name` | The dependency's plugin name, as it appears in its marketplace entry. Claude Code looks it up in the same marketplace as the declaring plugin unless you set `marketplace`. Required. |
| `version` | A [semantic-version range](https://github.com/npm/node-semver#ranges) such as `~2.1.0`, `^2.0`, `>=1.4`, or `=2.1.0`. For a git-backed dependency, check that its maintainer [tags releases](#tag-plugin-releases-for-version-resolution), and see [how a constraint resolves against tags](#how-a-constraint-resolves-against-tags). |
| `marketplace` | A different marketplace to resolve `name` in. An allowlist controls cross-marketplace dependencies, described in [Depend on a plugin from another marketplace](#depend-on-a-plugin-from-another-marketplace). |

A range doesn't match pre-release versions such as `2.0.0-beta.1` unless you opt in with a pre-release suffix such as `^2.0.0-0`.

### Bundle plugins for a team

To let users install a curated set of plugins with one command, publish a plugin whose manifest contains a `name` and a `dependencies` array. A plugin manifest needs only `name`, so this is a valid plugin.

For example, a platform team can publish role-specific bundles in an internal marketplace so users run one `claude plugin install` instead of installing each plugin separately:

```json .claude-plugin/plugin.json theme={null}
{
  "name": "backend-standard",
  "version": "1.0.0",
  "description": "Standard plugin set for backend engineers",
  "dependencies": [
    "secrets-vault",
    "deploy-kit",
    { "name": "db-migrate", "version": "^3.0" },
    "oncall-runbook"
  ]
}
```

To add a plugin to the standard set later, publish a new `backend-standard` version with the extra dependency. When the marketplace doesn't [auto-update by default](/docs/en/plugins/loading#which-marketplaces-and-plugins-auto-update), users either turn on auto-update for the marketplace or update manually:

* **Turn on auto-update for the marketplace**: the next auto-update moves the bundle to the new version and installs [the added dependency](#when-a-dependency-installs-automatically). That install requires Claude Code v2.1.319 or later.
* **Update manually**: run `claude plugin update backend-standard` in a shell, then `/reload-plugins` in an open session to install the newly added dependencies.

Your users follow the steps in [Keep plugins updated](/docs/en/plugins/install#keep-plugins-updated).

To deploy a bundle to everyone in an organization, an administrator adds it to `enabledPlugins` in managed settings. See [Pre-install and require plugins](/docs/en/plugins/org#pre-install-and-require-plugins).

### Depend on a plugin from another marketplace

By default, Claude Code doesn't install a dependency from a different marketplace than the declaring plugin's own, unless the user already has that dependency installed and enabled at the same scope. This default prevents one marketplace from silently installing plugins from a source the user hasn't reviewed.

To allow the install, add the target marketplace's name to the `allowCrossMarketplaceDependenciesOn` allowlist in the root marketplace's `marketplace.json`. The root marketplace is the one that hosts the plugin the user is installing.

The following `marketplace.json` allows `deploy-kit` to depend on a plugin from `your-shared-marketplace`:

```json .claude-plugin/marketplace.json theme={null}
{
  "name": "your-marketplace",
  "owner": { "name": "Your Org" },
  "allowCrossMarketplaceDependenciesOn": ["your-shared-marketplace"],
  "plugins": [
    {
      "name": "deploy-kit",
      "source": "./deploy-kit",
      "dependencies": [
        { "name": "audit-logger", "marketplace": "your-shared-marketplace" }
      ]
    }
  ]
}
```

If you leave `your-shared-marketplace` off this allowlist and a user installs `deploy-kit`, Claude Code doesn't install `audit-logger` for it:

* **Dependency declared in the marketplace entry**: `claude plugin install` refuses the install with a message that contains `Dependency "audit-logger@your-shared-marketplace" (required by deploy-kit@your-marketplace) is in marketplace "your-shared-marketplace", which is not in the allowlist` and names the field to set
* **Dependency declared in `plugin.json`**: the install completes without `audit-logger`, and `deploy-kit` then fails to load

The allowlist check doesn't apply to a dependency that is already enabled. If a user installs `audit-logger` from `your-shared-marketplace` themselves first, at the same scope, `deploy-kit` then installs without any change to the allowlist.

### Test a plugin and its dependency locally

If you're developing a plugin and the plugin it depends on at the same time, start Claude Code from your shell and load both with [`--plugin-dir`](/docs/en/plugins/cli-reference#flags-that-load-a-plugin-for-one-session):

```bash theme={null}
claude --plugin-dir ./my-dependency --plugin-dir ./my-plugin
```

The local copy of the dependency satisfies your plugin's dependency entry, so you don't need to install the dependency from its marketplace.

* **No `version` needed**: the local `plugin.json` doesn't need a `version` either, because a [version constraint](#declare-a-dependency-with-a-version-constraint) isn't checked against a local copy.
* **Entries that name a marketplace**: an entry that names a marketplace also matches the local copy on Claude Code v2.1.242 or later.

Until you install the dependency from its marketplace, your plugin stops loading whenever the local copy is disabled or absent:

* **You disabled the local copy**: your plugin is disabled at the next plugin load, with an error that ends `is disabled — enable it or remove the dependency`. When the error names the dependency as `<name>@inline`, that identifier refers to the `--plugin-dir` copy.
* **You started a session without the dependency's `--plugin-dir` flag**: the error reports the dependency as not installed. Pass the flag again, or install the dependency from its marketplace.

When both plugins are in one parent folder, you can pass that folder to `--plugin-dir` once. If the folder isn't itself a plugin, Claude Code loads it as a [folder of plugins](/docs/en/plugins/create#load-a-folder-of-plugins). Requires Claude Code v2.1.265 or later.

## Release a plugin that others depend on

If you maintain a plugin that other plugins depend on with a version constraint, tag its releases so those constraints can resolve. A constraint resolves against git tags on the repository that hosts the plugin. Tag the repository that the plugin's [plugin source](/docs/en/plugins/marketplace-reference#plugin-sources) in `marketplace.json` points at:

* **`github`, `url`, or `git-subdir` source**: the plugin's own repository, so the plugin's author creates the tags
* **Relative path such as `./plugins/secrets-vault`**: the marketplace repository, so the marketplace maintainer creates the tags

### Create a release tag

Tag each release as `<plugin-name>--v<version>`, where `<version>` matches the `version` field in that commit's `plugin.json`. The plugin-name prefix lets one marketplace repository host several plugins with independent version histories.

Create the tag from the plugin directory, with an `origin` remote configured to receive the pushed tag, using [`claude plugin tag`](/docs/en/plugins/cli-reference#plugin-tag):

```bash theme={null}
claude plugin tag --push
```

The command builds the tag name from the plugin's manifest. Before creating the tag, it runs these checks:

* Validates the plugin
* Checks that `plugin.json` and the marketplace entry agree on the version, when the plugin directory is inside a marketplace checkout
* Requires a clean working tree under the plugin directory
* Refuses if the tag already exists

A successful run prints `Created tag secrets-vault--v2.1.0`. With `--push`, it also prints `Pushed to origin`. Without `--push`, it prints the `git push` command to run yourself.

Pass `--dry-run` to see the plan without creating anything.

The [`claude plugin tag` reference](/docs/en/plugins/cli-reference#plugin-tag) lists the remaining flags.

You can also run `git tag secrets-vault--v2.1.0` directly, as long as you keep the `version` in `plugin.json` and in the marketplace entry in sync yourself.

### Constrain a dependency that has a non-git source

Tag-based resolution applies only to git-backed sources. For a dependency with an `npm`, `archive`, or `command` [plugin source](/docs/en/plugins/marketplace-reference#plugin-sources), your users can get a version outside the constraint. The constraint is still checked when the plugin loads, and the dependent plugin is disabled if the installed version doesn't satisfy it.

For `npm`, `archive`, and `command` sources, the version checked is the `version` in the dependency's `plugin.json`. Set one there before you constrain that dependency, because a `plugin.json` that sets no version satisfies no constraint.

Claude Code never installs a dependency with a `command` source itself, so users [install it first](/docs/en/plugins/marketplace-reference#command-plugin-source). It also never runs a dependency's [`headersHelper`](/docs/en/plugins/host-marketplace#authenticate-archive-downloads), so users also install a dependency whose marketplace entry sets one before they install your plugin.

### When a dependency installs automatically

Besides `claude plugin install`, these operations also install a missing declared dependency, and the [`command` and `headersHelper` limits](#constrain-a-dependency-that-has-a-non-git-source) apply to them too:

* `/reload-plugins`
* Auto-update of the dependent plugin's marketplace
* Re-running `claude plugin install` on the dependent plugin
* Updating the dependent plugin with `claude plugin update` or **Update now** in `/plugin`, unless [non-essential traffic is turned off](/docs/en/plugins/troubleshooting#dependency-errors). Requires Claude Code v2.1.319 or later
* `claude plugin marketplace add`

## How dependencies behave for your users

These sections describe how Claude Code resolves, checks, and combines the constraints you declare once your plugin is installed alongside others.

### How a constraint resolves against tags

To resolve `{ "name": "secrets-vault", "version": "~2.1.0" }` against tags, Claude Code looks up the highest `secrets-vault--v` tag that satisfies `~2.1.0` on the repository that hosts `secrets-vault`. If that release doesn't support a user's Claude Code version, the user can get [an earlier release](/docs/en/plugins/publish#offer-an-earlier-compatible-release) that satisfies `~2.1.0`. When no tag satisfies `~2.1.0`, the install either fails or uses the marketplace's current copy:

* **Plugin with its own repository**: the install fails with a message containing `Dependency "secrets-vault@your-marketplace" has no git tag satisfying`.
* **Plugin referenced by a relative path**: the install uses the marketplace's current copy instead, and the constraint is checked when the plugin loads. If that copy is outside the range, the dependent plugin stays disabled and `claude plugin list` shows `Requires "secrets-vault@your-marketplace" ~2.1.0, installed 3.0.0`.

For a plugin the marketplace references by a relative path, a marketplace you added as a local folder path also resolves constraints against that folder's git tags, when the folder is a git repository. A local folder that isn't a git repository has no tags, so Claude Code installs the dependency from the folder's current contents instead.

### Confirm the resolved version

To confirm which version a constraint resolved to, run `claude plugin list` in your shell. A tag-resolved dependency shows its version with a 12-character commit suffix, such as `2.1.0-8713c5b11005`.

Constraint checks use the tag's version rather than the `version` in `plugin.json`, even if `plugin.json` at that commit lags behind.

If you force-move a tag to a different commit, the next install fetches that commit's content instead of reusing a stale cached copy. See [Versions and updates](/docs/en/plugins/loading#versions-and-updates) for how a plugin's version becomes its cache key.

### Combine constraints from several plugins

When several installed plugins constrain the same dependency and Claude Code installs or updates it from tags, it looks up the highest tag that satisfies all of their ranges.

Common combinations resolve like this:

| Plugin A requires | Plugin B requires | Result |
| :- | :- | :- |
| `^2.0` | `>=2.1` | A `2.x` version at or above `2.1.0` satisfies both plugins. |
| `~2.1` | `~3.0` | Installing plugin B fails with a `has conflicting version requirements` message. Plugin A and the dependency stay as they were. |
| `=2.1.0` | none | The dependency stays at `2.1.0`. Auto-update skips newer versions while plugin A is installed. |

If the installed plugins' ranges don't overlap, auto-update leaves that dependency at its current version, and the `/plugin` **Errors** tab shows an entry naming the constraining plugin. If they overlap but no tag falls in the range, auto-update falls back to the marketplace's current copy. It skips the update when that copy's `version` falls outside any installed plugin's range.

When a user uninstalls the last plugin that constrains a dependency, the dependency is no longer constrained to a version range and resumes tracking its marketplace entry on the next update.

### Dependencies when your plugin loads from claude.ai

When a user turns your plugin on for their claude.ai account, Claude Code loads it as `<name>@synced`, [with no marketplace](/docs/en/plugins/loading#synced-plugins). For that copy of your plugin, Claude Code counts a dependency entry that names a marketplace as met when the user has either of these:

* **The dependency from its marketplace**: installed from the marketplace your entry names, and enabled. Claude Code checks a `version` range in your entry against the installed copy's version.
* **A claude.ai plugin of the same name**: enabled from their claude.ai account. Claude Code checks a `version` range in your entry against that plugin's `version`, and a plugin that states no `version` passes the check.

If you tell users to turn your plugin on from claude.ai, tell them to turn the dependency on there too, or to install it from its marketplace.

A claude.ai plugin meets the entry only when your plugin also loads from claude.ai.

## See also

* [`claude plugin prune`](/docs/en/plugins/cli-reference#plugin-prune): remove auto-installed dependencies no plugin needs anymore
* [Host a marketplace](/docs/en/plugins/host-marketplace): release channels and recommending other plugins