# Host and maintain a marketplace
Source: https://code.claude.com/docs/en/plugins/host-marketplace

Publish a plugin marketplace where users can reach it, grant access to a private one, and release updates and renames without breaking installs.

Hosting a marketplace means putting your `marketplace.json` catalog where other people can add it with `/plugin marketplace add`, install its plugins, and keep receiving your changes after you push.

This page is for the person who operates a marketplace.

> [!NOTE]
>
> These cases are covered on other pages:
>
> * **You haven't written the catalog file yet**: start with [Create a marketplace](/docs/en/plugins/create-marketplace)
> * **You want to require, restrict, or pre-install marketplaces across an organization's machines**: read [Manage plugins for your organization](/docs/en/plugins/org)

Start with [Host your marketplace](#host-your-marketplace) to pick a host and the command your users run. Read [Keep users up to date](#keep-users-up-to-date) before your first release. Read [Rename or remove a plugin](#rename-or-remove-a-plugin) before you change a plugin's `name`.

## Host your marketplace

You can host the marketplace on GitHub, on another git host, as a hosted `marketplace.json` URL, or in a directory on a shared filesystem. Send your users the add command for your host and tell them what they need on their machine:

| Host | Users run, in a Claude Code session | What users need |
| :- | :- | :- |
| GitHub | `/plugin marketplace add your-org/your-marketplace` | `git`, and for a private repository the access described under [Grant access to a private marketplace](#grant-access-to-a-private-marketplace) |
| GitLab, Bitbucket, GitHub Enterprise Server, or another git host | `/plugin marketplace add https://gitlab.example.com/team/plugins.git` | `git`, and access to the host from their machine. Send the full URL, because `owner/repo` shorthand always means github.com |
| A hosted `marketplace.json` URL | `/plugin marketplace add https://plugins.example.com/marketplace.json` | HTTPS access to the URL. Users don't need `git` for the catalog itself |
| A directory on a shared filesystem | `/plugin marketplace add /Volumes/shared/claude-plugins` | Read access to the path |

To pin a branch or tag of a GitHub or git-URL marketplace, tell users to append `#<ref>`, as in `your-org/your-marketplace#stable`. The [plugin commands reference](/docs/en/plugins/cli-reference#plugin-marketplace-add) lists every form the command accepts.

Users install a plugin by its entry's `name` and the top-level `name` in your `marketplace.json`, as in `/plugin install code-formatter@your-marketplace`.

### Register the marketplace for everyone in a repository

To share the marketplace with everyone who works in one repository, run `claude plugin marketplace add your-org/your-marketplace --scope project` there once from your shell and commit the `.claude/settings.json` it writes. Claude Code then registers the marketplace for each teammate who [trusts the folder](/docs/en/plugins/org#require-plugins-per-repository).

### Avoid relative-path entries in a URL-hosted marketplace

When users add your marketplace as a bare `marketplace.json` URL, Claude Code downloads only that file. An entry in your `plugins` array whose `source` is a relative path such as `./plugins/formatter` then fails at install with [`its marketplace entry path does not stay inside the marketplace directory`](/docs/en/plugins/troubleshooting#plugins-with-relative-paths-fail-in-url-based-marketplaces). Give every entry a source that can be fetched on its own, such as a `github` repository or an `archive` URL, or host the marketplace in a git repository so Claude Code clones the whole tree.

### Stay within the download limits for hosted files

When users add your marketplace as a `marketplace.json` URL, or install an entry with an [`archive`](/docs/en/plugins/marketplace-reference#archive-plugin-source) source, Claude Code downloads the file from your server. The download fails past the limits in this table, so size your files and configure your server to stay inside them.

| File | Largest download | Time for your server to respond | Redirects |
| :- | :- | :- | :- |
| `marketplace.json` from a `url` marketplace source | 5 MiB | 10 seconds | A redirect to a different origin must use `https://` and can't point at a loopback, link-local, or cloud-metadata host, so a redirect from `https://` to `http://` fails |
| Zip from an `archive` plugin source | 256 MiB | 120 seconds | At most five. Every redirect target must use `https://` and can't point at a loopback, link-local, or cloud-metadata host |

A request that a redirect sends to a different origin carries none of the headers you configured on the marketplace source or the plugin entry.

After an archive downloads, the install fails when the zip exceeds any of these extraction limits:

* **Entries**: 100,000 files and directories
* **File size**: 512 MiB for any one file, uncompressed
* **Total size**: 1 GiB uncompressed
* **Compression ratio**: uncompressed content 50 times the size of the zip

### Edit plugins in place on a shared directory

When users add your marketplace from a shared directory, Claude Code reads plugins with relative-path sources directly from that directory instead of copying them. Users see your edits when they next start a session or run `/reload-plugins`, without an update step or a version bump.

### Keep plugin files out of Git LFS

Keep the files your plugins need out of [Git LFS](https://git-lfs.com). When users add a marketplace hosted in a git repository, or install a git-based plugin it lists, Claude Code clones that marketplace or plugin repository onto their machine. The clone never downloads LFS content, so LFS-tracked files arrive as pointer files.

### Share files within a marketplace with symlinks

To share files between your plugin and other parts of the same marketplace, create symbolic links inside your plugin directory. When Claude Code copies the plugin into its cache, it handles each symlink by where the target resolves:

* **Within the plugin's own directory**: the symlink is preserved as a relative symlink in the cache, so it keeps resolving to the copied target at runtime.
* **Elsewhere within the same marketplace**: the symlink is dereferenced. The target's content is copied into the cache in its place. This lets a meta-plugin's `skills/` directory link to skills defined by other plugins in the marketplace.
* **Outside the marketplace**: the symlink is skipped for security.

For plugins installed from a local path, or from a [`command` source](/docs/en/plugins/marketplace-reference#command-plugin-source) whose `mode` is the default `copy`, Claude Code preserves only symlinks that resolve within the plugin's own directory and skips all others.

The following command creates a link from inside a marketplace plugin to a shared skill defined by a sibling plugin. On Windows, use `mklink /D` from an elevated Command Prompt or enable Developer Mode:

```bash theme={null}
ln -s ../../shared-plugin/skills/foo ./skills/foo
```

## Distribute through organization settings

On a Team or Enterprise plan, you can also distribute the marketplace through the [**Marketplaces** tab or page in **Organization settings**](https://claude.ai/admin-settings/skills?tab=marketplaces). Organization sync reads the repository through your organization's GitHub or GitLab connection on claude.ai, so your users' git credentials aren't involved.

Organization sync is stricter about the repository than `/plugin marketplace add` is:

* **Marketplace repository**: on github.com and gitlab.com, it must be private or internal
* **Plugin sources**: organization sync accepts only some [source types](/docs/en/plugins/marketplace-reference#plugin-sources)
* **Top-level `bin/` directory**: claude.ai rejects a plugin that has one and syncs the rest of the marketplace. The error message starts with `Plugin contains a top-level bin/ directory`. Keep executables in another directory, such as `scripts/`, and reference them as `${CLAUDE_PLUGIN_ROOT}/scripts/<name>` from your hooks or MCP server configs

[Sync your organization's plugins from a repository](https://claude.com/docs/plugins/org-sync) on claude.com lists the accepted sources, the GitLab setup, and the `bin/` error, and [Manage plugins for your organization](https://claude.com/docs/plugins/admin) covers the admin workflow.

## Grant access to a private marketplace

When a user adds, installs from, or updates your marketplace, Claude Code runs `git` on their machine with interactive prompts turned off and relies on whatever credentials that machine already holds. Claude Code has no git token of its own, and `marketplace.json` has no field for one.

You choose whether the clone runs over SSH or HTTPS by the form of the add command you send users:

* **GitHub `owner/repo`**: Claude Code probes `ssh -T git@github.com` and clones over SSH when the probe succeeds. If the probe fails, or the SSH clone itself fails, it usually clones over HTTPS. Users on machines without a GitHub SSH key can set `CLAUDE_CODE_PLUGIN_PREFER_HTTPS=1` to skip the probe and clone over HTTPS.
* **`git@host:path.git`**: SSH.
* **`https://example.com/repo.git`**: HTTPS.

Tell users what each protocol needs on their machine:

* **SSH**: the key must work without a passphrase prompt, for example because it's loaded in `ssh-agent`. The host must already be in `known_hosts`.
* **HTTPS**: Claude Code leaves the user's git credential helper enabled but forbids it from prompting, and doesn't run askpass programs such as one set in `GIT_ASKPASS`. A credential the helper already stores works; one it would have to ask for fails. On GitHub, `gh auth login` followed by `gh auth setup-git` stores one.

For a GitHub Enterprise Server host, users need git access to that host from their machine. See [Plugin marketplaces on GHES](/docs/en/github-enterprise-server#plugin-marketplaces-on-ghes) for what each Claude Code surface needs to reach a GHES-hosted marketplace.

If you [distribute through organization settings](#distribute-through-organization-settings) on claude.ai instead, your users' git credentials aren't involved.

### Serve users who have no git-host account

Users without a git-host account can add a marketplace you serve as a `marketplace.json` URL or from a shared directory, but they can install only the plugins whose entry sources they can also reach. An entry that points at a private `github` repository still fails at install for them, because Claude Code fetches it with the same non-interactive `git` it uses for a git-hosted marketplace.

These entry sources need no git account:

* **`archive`**: a zip downloaded over HTTPS. Users need neither `git` nor an account, only network access to the URL. Pin each archive with `sha256` so Claude Code refuses a changed download. To send credentials with the download, see [Authenticate archive downloads](#authenticate-archive-downloads).
* **A public git repository**: Claude Code clones a public `url` or `git-subdir` source over HTTPS without credentials when the entry gives an `https://` URL. For a `github` source, or a `git-subdir` source written as `owner/repo`, tell users without a GitHub SSH key to set `CLAUDE_CODE_PLUGIN_PREFER_HTTPS=1`.

Keep `CLAUDE_CODE_PLUGIN_PREFER_HTTPS=1` in your instructions even if `claude plugin install` succeeds without it from the shell on a machine with no SSH key. For a `github` source, that command can fall back to HTTPS on its own, printing `SSH not configured, cloning via HTTPS`. Installs and updates from `/plugin` inside a session don't fall back, so without the variable they fail for users who have no GitHub SSH key.

For a team on one network, a `directory` marketplace on a shared filesystem also works without git accounts. Users need only read access to the path.

### What background auto-update does with credentials

Background auto-update is Claude Code's unattended refresh of marketplaces and installed plugins after a session starts. It's off for your marketplace until a user or admin turns it on, as covered under [Keep users up to date](#keep-users-up-to-date).

When it's on for a private marketplace, the background check for new commits uses the user's configured git credential helpers and never prompts. Each kind of remote and helper gives a different result:

* **SSH remotes**: a key loaded in `ssh-agent` authenticates the check.
* **HTTPS remotes with a stored credential**: a helper that can supply a stored credential without prompting authenticates the check. Git Credential Manager, the macOS Keychain helper, and `git-credential-store` work this way once they hold a credential for the host.
* **HTTPS remotes with a helper that needs to prompt**: the helper can't answer in the background. The update fails quietly and the existing checkout stays in place, so the user's plugins keep working from the last synced state.

After the check, Claude Code does one of the following:

* **The checkout is up to date**: Claude Code leaves it as it is.
* **The check finds new commits, or fails because it can't reach or authenticate to the remote**: Claude Code clones the marketplace again and replaces the existing checkout with the new clone. If that clone fails, the existing checkout stays in place. The re-clone can [time out on large repositories](/docs/en/plugins/troubleshooting#git-clone-timed-out-after-120s).

To keep a private marketplace current, a user can do either of the following:

* **Store a credential**: sign in to the credential helper first so it holds a credential for the host. For GitHub, run `gh auth login`, then `gh auth setup-git`.
* **Keep the checkout on failure**: if the user sets `CLAUDE_CODE_PLUGIN_KEEP_MARKETPLACE_ON_FAILURE=1`, Claude Code keeps the existing checkout without attempting the re-clone when the background check can't reach or authenticate to the remote. Plugins keep working from the last synced state.

If a user sets `GITHUB_TOKEN` or another provider token in the environment, that alone doesn't authenticate the background check. A token takes effect through a credential helper, such as the `gh` CLI's helper, which reads `GH_TOKEN` and `GITHUB_TOKEN`.

## Roll out to a whole company

Rolling a plugin out to a company involves you as the marketplace owner, an administrator who controls managed settings, and each person who uses Claude Code. You can run the rollout without the administrator, in which case each person adds the marketplace and installs the plugin themselves.

| Who | What they do | Where it's covered |
| :- | :- | :- |
| You, the marketplace owner | Keep the catalog in a repository only the company can read, send the add command for your host, and say what each person needs on their machine | [Host your marketplace](#host-your-marketplace) and [Grant access to a private marketplace](#grant-access-to-a-private-marketplace) |
| An administrator | Registers the marketplace and turns its plugins on for everyone with `extraKnownMarketplaces` and `enabledPlugins` in managed settings, and sets `autoUpdate` there | [Require a marketplace and its plugins](/docs/en/plugins/org#require-a-marketplace-and-its-plugins) and [Set update policy](/docs/en/plugins/org#set-update-policy) |
| Each person | Needs read access to a private git repository, with credentials already stored on their machine. Without an administrator, they also run the add and install commands | [Add a private marketplace](/docs/en/plugins/install#add-a-private-marketplace) |

For users who have no git-host account, these sections each cover one way to reach them:

* **Entry sources that need no git account**: [Serve users who have no git-host account](#serve-users-who-have-no-git-host-account)
* **A pre-populated plugins directory**: [Seed containers and CI](/docs/en/plugins/org#seed-containers-and-ci), which also serves users who have no git-host account
* **claude.ai organization settings**: [Distribute through organization settings](#distribute-through-organization-settings), where your users' git credentials aren't involved

## Keep users up to date

Your changes reach users through background auto-update, once it's turned on for your marketplace, or when users update the plugin themselves. In both cases a user gets a new copy of a plugin only when its computed version changes, as described under [Release a new version](#release-a-new-version).

### Turn on auto-update

Background auto-update is off for your marketplace by default, and `marketplace.json` has no field to turn it on. A user or an admin turns it on:

* **Tell users to turn it on**: each user goes to **Marketplaces** in `/plugin`, selects your marketplace, and turns on auto-update.
* **Ask an admin to set it**: if an admin sets `"autoUpdate": true` on your marketplace's `extraKnownMarketplaces` entry in managed settings, it's on for everyone who receives those settings. See [Set update policy](/docs/en/plugins/org#set-update-policy).

Without auto-update, users receive your changes when they run `/plugin marketplace update <name>` in a session or `claude plugin update <plugin>@<name>` in the shell.

For auto-update timing, see [When auto-update runs](/docs/en/plugins/loading#when-auto-update-runs).

### Release a new version

To release a new version to users, change the plugin's `version`. Users get a new copy only when the plugin's computed version differs from the one they have. That version comes from `plugin.json` first, then from the marketplace entry, per [Versions and updates](/docs/en/plugins/loading#versions-and-updates).

A plugin that users [load in place](/docs/en/plugins/loading#find-plugins-on-disk) from a marketplace they added from a local path isn't controlled by `version`. It loads your current files at every session start, whatever its version string says.

For every install other than an in-place load or one from a `command` source, either increase `version` on each release or omit it:

* **Bump `version` on each release**: users stay on their cached copy until the string changes. If you set `"version": "1.0.0"` and push new commits without changing it, users don't receive them.
* **Omit `version`**: users track your commits instead. Leave `version` out of both `plugin.json` and the marketplace entry.

Don't set `version` in both `plugin.json` and the marketplace entry. If you do, Claude Code uses the `plugin.json` value without warning, and `claude plugin validate` reports the mismatch as `Entry declares version "<a>" but <path>/plugin.json says "<b>"`.

### Hold users on one version

To hold users on a version, choose which ref, commit, or tag they get:

* **`ref` and `sha` on the plugin entry**: `ref` names a branch or tag and `sha` names a commit for a `github`, `url`, or `git-subdir` source. See [Plugin sources](/docs/en/plugins/marketplace-reference#plugin-sources).
* **`#<ref>` on the add command**: users who add `your-org/your-marketplace#stable` get that branch or tag of the catalog. For two release lines at once, see [Run release channels](#run-release-channels).
* **`<plugin>--v<version>` tags**: a dependency's version range resolves against these tags. See [Release a plugin that others depend on](/docs/en/plugins/dependencies#tag-plugin-releases-for-version-resolution).

[Release a new version](#release-a-new-version) says when a changed entry reaches users.

### Change the command of a command source

If you change the `command` of a [`command` source](/docs/en/plugins/marketplace-reference#command-plugin-source), or switch its `mode`, Claude Code runs the new command only after a user installs or updates the plugin again.

After a user's copy of your marketplace picks up the change, that user sees the following:

* **No more background runs**: the [once-per-session run](/docs/en/plugins/loading#when-a-command-source-re-runs) of the command stops for that user, so the tool's new output doesn't reach them.
* **An entry in the `/plugin` Errors tab**: the entry shows the new command and the `claude plugin update` command to run.

Tell users to run the `claude plugin update` command that entry shows, in a terminal. Claude Code shows them the new command and asks them to accept it.

## Run release channels

To offer stable and early-access tracks, host two marketplaces whose entries point at different refs of the same plugin, and let each user add the one they want.

Give the two `marketplace.json` files different `name` values. Claude Code identifies a marketplace by its `name`, so a user can't have two marketplaces with the same name registered at once.

With these two catalogs, users who add `stable-tools` install `code-formatter` from the `stable` branch, and users who add `latest-tools` install it from `latest`:

```json theme={null}
{
  "name": "stable-tools",
  "owner": { "name": "Your Org" },
  "plugins": [
    { "name": "code-formatter", "source": { "source": "github", "repo": "your-org/code-formatter", "ref": "stable" } }
  ]
}
```

```json theme={null}
{
  "name": "latest-tools",
  "owner": { "name": "Your Org" },
  "plugins": [
    { "name": "code-formatter", "source": { "source": "github", "repo": "your-org/code-formatter", "ref": "latest" } }
  ]
}
```

Give the two refs different `plugin.json` versions, or omit `version` so the commit SHA distinguishes them. Updates are detected by comparing versions, so a ref that moves without a version change leaves users on the cached copy.

To assign the channels to user groups instead of letting users choose, an admin gives each group the matching `extraKnownMarketplaces` entry, as described under [Set update policy](/docs/en/plugins/org#set-update-policy).

## Rename or remove a plugin

A plugin's `name` is its identifier. Users reference it in the `enabledPlugins` and `pluginConfigs` settings keys and in `/plugin install`, so changing it breaks every existing install.

To change the label users see in `/plugin` without breaking anything, set `displayName` in `plugin.json` and keep `name` unchanged.

### Migrate users with a renames map

When you must change a `name`, add a top-level `renames` map to `marketplace.json` so Claude Code migrates existing users instead of reporting [`Plugin "<name>" not found in marketplace`](/docs/en/plugins/troubleshooting#plugin-not-found-in-marketplace). Do the same when you remove an entry from `plugins`.

Map each former name to its current name, or to `null` when the plugin is gone. This marketplace renames `formatter` to `code-formatter` and records that `legacy-linter` was removed:

```json theme={null}
{
  "name": "your-marketplace",
  "owner": { "name": "Your Org" },
  "plugins": [
    { "name": "code-formatter", "source": "./plugins/code-formatter" }
  ],
  "renames": {
    "formatter": "code-formatter",
    "legacy-linter": null
  }
}
```

After you push, a user who still has the old name enabled sees one of these results:

* **Renamed entry**: the plugin loads under its new name. `claude plugin list` and the plugin's details under `/plugin` show `Renamed to "code-formatter" in the "your-marketplace" marketplace` once, and Claude Code rewrites the old key to the new one in `enabledPlugins` and `pluginConfigs` in the user, project, and local settings scopes.
* **`null` entry**: the old key is dropped from those scopes and the user sees `Removed from the "your-marketplace" marketplace`.
* **Enabled in managed settings**: the plugin still loads under its new name, but Claude Code can't rewrite managed settings, so the notice recurs until an admin updates `enabledPlugins` there.

If users see [`Plugin "<name>" not cached at <path>`](/docs/en/plugins/troubleshooting#plugin-not-cached-at) for a renamed plugin, have them run `/reload-plugins` in a Claude Code session.

Treat `renames` as append-only history. Keep old entries after everyone has migrated. When you rename again, add a second entry rather than editing the first, because Claude Code follows the chain from the oldest name.

In your shell, run `claude plugin validate .` after editing the map. It rejects a chain that cycles or that ends anywhere other than `null` or a name in `plugins`, with `renames.<name>: chain does not resolve`.

### Uninstall removed plugins from users' machines

To uninstall a removed plugin from users' machines rather than leave a copy behind, set `"forceRemoveDeletedPlugins": true` at the top level of `marketplace.json`. After a user's copy of your marketplace [picks up your changes](#turn-on-auto-update), Claude Code does the following when it starts a session on that user's machine:

1. Compares what users installed from your marketplace against the entries and the `renames` map, and treats any plugin that is neither listed nor renamed as removed.
2. Uninstalls newly removed plugins at user scope, and at project and local scope for the folder that the session started in. Plugins installed only through managed settings stay in place.
3. Lists each uninstalled plugin under **Needs attention** on the **Installed** tab in `/plugin`.

On v2.1.348 or later, removed plugins stay installed for users whose `github` or `git` marketplace source has a [`path` field](/docs/en/plugins/marketplace-reference#fields-by-type) other than `.claude-plugin/marketplace.json`.

## Authenticate archive downloads

To authenticate an [`archive`](/docs/en/plugins/marketplace-reference#archive-plugin-source) download, such as a download from a private registry, set the HTTP headers Claude Code sends with it. You can set `headers` in either of these places:

* **The marketplace's `url` source**: the `url` source you registered the marketplace from, such as an [`extraKnownMarketplaces`](/docs/en/settings-reference#extraknownmarketplaces) entry.
* **The plugin's entry**: on Claude Code v2.1.238 or later, you can set it on the plugin's `marketplace.json` entry instead, beside `source`.

In either place, set a `headersHelper` command instead of `headers` when the value is short-lived, such as a token your registry generates on request. Claude Code runs the command and sends the JSON object it prints as that place's headers. Requires Claude Code v2.1.238 or later.

The [marketplace reference](/docs/en/plugins/marketplace-reference#plugin-entries) lists the `headers` and `headersHelper` entry fields.

The place you choose decides which downloads get the headers and when Claude Code runs the command:

| Place | Downloads that get the headers | When Claude Code runs a `headersHelper` set there |
| :- | :- | :- |
| Marketplace `url` source | Archive downloads on the marketplace URL's origin, meaning the same scheme, host, and port | Before each fetch of the marketplace's `marketplace.json` and before each archive download on that origin. Claude Code reuses one run's output for up to 60 seconds |
| Plugin entry | That entry's download only | Only when a user [installs or updates that one plugin by itself](#how-users-accept-a-headershelper-command) |

For a header name that's set twice, Claude Code sends one value:

* **Set in both places**: the plugin entry's value
* **Set in `headers` and by the command in the same place**: the command's value

### Add a headersHelper to a plugin entry

This entry sets `headersHelper` beside `source`. It also sets [`"strict": false`](/docs/en/plugins/marketplace-reference#strict-mode), which Claude Code requires of a `marketplace.json` entry that sets `headersHelper`:

```json theme={null}
{
  "name": "my-plugin",
  "description": "Formatting commands for internal services",
  "strict": false,
  "source": {
    "source": "archive",
    "url": "https://registry.example.com/plugins/my-plugin-2.1.0.zip"
  },
  "headersHelper": "/opt/bin/mint-registry-token.sh"
}
```

To check the entry, run `claude plugin install my-plugin@your-marketplace` in your shell. Claude Code shows you the command and the archive URL, and downloads the zip after you accept.

### Write the headersHelper command

Whether you set `headersHelper` on a marketplace's `url` source or on a plugin entry, write the command to meet these requirements:

* **Command text**: at most 500 characters of printable ASCII, with no run of four or more spaces.
* **Output**: print one JSON object of header names and string values on stdout, then exit 0 within 10 seconds.
* **Shell and working directory**: Claude Code runs the command through `sh`, or through `cmd.exe` on Windows. The working directory is the configuration directory, which is `~/.claude` or [`CLAUDE_CONFIG_DIR`](/docs/en/env-vars#variables). Give an absolute path or a command on `PATH`, because a relative path resolves against that directory, not the user's project.
* **Variables Claude Code removes**: when the command is set in a `marketplace.json` entry, or in a project's `.claude/settings.json` or `.claude/settings.local.json`, Claude Code removes from the environment every variable whose name looks like a credential, by the [same rule it applies to an MCP `headersHelper`](/docs/en/mcp#which-variables-a-helper-can-read). `ANTHROPIC_API_KEY` and `MY_REGISTRY_TOKEN` are both removed, so have the command read its credential from a file or a credential store. This removal doesn't apply to a command set in user settings, a `--settings` file, or managed settings.
* **Variables Claude Code sets**: `CLAUDE_CODE_MARKETPLACE_URL` and `CLAUDE_CODE_MARKETPLACE_NAME` for a `url` source's command, and `CLAUDE_CODE_PLUGIN_NAME` and `CLAUDE_CODE_PLUGIN_ARCHIVE_URL` for an entry's command. `CLAUDE_CODE_MARKETPLACE_NAME` is unset on the first fetch after a user adds a marketplace by URL, because that fetch is what supplies the name.

A command that mints a bearer token prints an object like this one:

```json theme={null}
{"Authorization": "Bearer eyJhbGciOiJSUzI1NiJ9"}
```

### When Claude Code skips a headersHelper command or drops its output

A `headersHelper` command doesn't run, or headers from `headers` or from the command's output are dropped, when one of the following applies:

* **Command fails**: if the command exits non-zero, runs past 10 seconds, or prints anything other than a JSON object of string values, the fetch or download the command was run for doesn't happen.
* **Marketplace URL doesn't start with `https://`**: that `url` source's command doesn't run, and requests carry only the headers listed in its `headers` field.
* **Redirect leaves the origin**: when a download is redirected off the archive URL's origin, the redirected request carries no `headers` values or command output from either the marketplace `url` source or the plugin entry.
* **Entry sets a routing or identity header**: Claude Code drops request-routing and client-identity names such as `Host`, `Cookie`, and `X-Forwarded-*` from an entry's `headers` and command output, and keeps authentication names such as `Authorization`. Every `marketplace.json` entry is filtered this way. For an inline plugin entry in settings, see [`extraKnownMarketplaces`](/docs/en/settings-reference#extraknownmarketplaces).
* **Command set in an `--add-dir` directory's settings**: the command is ignored, on a `url` source and on an [inline plugin entry](/docs/en/settings-reference#extraknownmarketplaces) alike, and only that file's `headers` are sent.
* **Managed settings block the command**: setting [`disableCommandPluginSources`](/docs/en/settings-reference#disablecommandpluginsources) to `true` blocks `headersHelper` commands, and [`allowManagedHooksOnly`](/docs/en/settings-reference#allowmanagedhooksonly) blocks them too unless `disableCommandPluginSources` is explicitly `false`. Under either block, Claude Code still runs the command for a marketplace that managed settings themselves declare.

### How users accept a headersHelper command

Each time a user installs or updates a single plugin in these places, they see the entry's `headersHelper` command and archive URL, and the command runs only after they accept:

* **Terminal session**: from the plugin's own view in `/plugin`.
* **Shell**: with `claude plugin install` or `claude plugin update`.
* **VS Code extension**: from the [**Manage plugins** dialog](/docs/en/vs-code-guide#manage-plugins), with version 2.1.290 or later of the extension.

In a non-interactive shell, pass [`--yes`](/docs/en/plugins/cli-reference#plugin-install) to accept the command. To accept only the command that a previous `--json` run displayed, pass [`--accept-command`](/docs/en/plugins/cli-reference#plugin-install) with the `sha256` the run reported.

In these places, Claude Code runs only the command it showed, for the archive URL it showed. If the entry's command or archive URL changed in between, Claude Code refuses the install or update. A change in the query string alone doesn't count, except in the VS Code extension or with `--accept-command`.

If a user on v2.1.339 or later [types `/plugin install`](/docs/en/plugins/install#install-a-plugin) in these forms, the `headersHelper` command or [`command` source](/docs/en/plugins/marketplace-reference#command-plugin-source) runs without a prompt, and they see it afterward:

* `<plugin>@<marketplace>`, typed or picked from the command's suggestion list, for the official marketplace or one [declared in user settings](/docs/en/plugins/loading#check-which-stage-a-plugin-reached), a `--settings` file, or managed settings
* A [git address](/docs/en/plugins/install#install-from-a-git-address) such as `owner/repo`, alone or after [`--marketplace`](/docs/en/plugins/install#add-a-marketplace-and-install-in-one-command)

### Installs and updates that refuse a command instead of asking

On any operation other than a single-plugin install or update, Claude Code neither runs an entry's command nor downloads its archive. The plugin stays at its installed version or stays uninstalled, and the user sees one of these results:

* **Installing several plugins at once, from a plugin suggestion, or as another plugin's dependency**: Claude Code refuses the plugin that has the command and directs the user to that plugin's own view in `/plugin`. The other plugins in a bulk install still install. A plugin that depends on the refused plugin fails to install until the user installs the refused plugin by itself.
* **Background auto-update, or session start for a plugin whose archive was never downloaded**: Claude Code lists the plugin in the `/plugin` Errors tab so the user knows to install or update it themselves.

### When a marketplace `url` source's command runs

You declare a marketplace `url` source's `headersHelper` in a settings file, such as an [`extraKnownMarketplaces`](/docs/en/settings-reference#extraknownmarketplaces) entry, rather than in the catalog the marketplace publishes. Claude Code therefore doesn't ask the user to accept it on each install or update. Instead, the settings file that declares it decides when Claude Code runs it:

| Settings file | When Claude Code runs the command |
| :- | :- |
| User settings, a `--settings` file, or a managed settings file on the machine | Without asking, including during a background marketplace refresh |
| A project's `.claude/settings.json` or `.claude/settings.local.json` | Only after the user accepts the [workspace trust dialog](/docs/en/permissions#what-runs-before-you-trust-a-folder) for that folder itself. A `-p` or SDK session doesn't count as accepting it, and neither does trust granted to a parent folder |
| Server-managed settings | In an interactive session where Claude Code [asks for approval](/docs/en/server-managed-settings#security-approval-dialogs), only after the user approves the delivered settings. In one where Claude Code skips the dialog, without asking |

For an [inline plugin entry](/docs/en/settings-reference#extraknownmarketplaces) in one of these files, Claude Code requires the same folder trust or settings approval as for a marketplace-level command in that file. Each install or update also follows [How users accept a headersHelper command](#how-users-accept-a-headershelper-command).

## Depend on and recommend other plugins

An entry can declare dependencies on other plugins. For version ranges, the `<plugin>--v<version>` git-tag convention they resolve against, and dependencies on another marketplace's plugins, see [Plugin dependencies](/docs/en/plugins/dependencies).

To have Claude Code suggest a plugin when a project matches it, add a `relevance` block to the entry with the signals that identify the project. Users see these suggestions only when an admin lists your marketplace in `pluginSuggestionMarketplaces`. For the signals and the enablement step, see [Plugin relevance](/docs/en/plugins/relevance).

## Work around what a marketplace can't do

Some things owners ask for have no field in `marketplace.json`. Here is the nearest option for each:

* **Restrict what else users install**: the marketplace allowlist is a managed setting, `strictKnownMarketplaces`. See [Restrict what users can install](/docs/en/plugins/org#restrict-what-users-can-install).
* **Install or enable a plugin without the user asking**: no entry field installs a plugin. Managed `enabledPlugins` does that for a fleet; see [Pre-install and require plugins](/docs/en/plugins/org#pre-install-and-require-plugins).
* **Show different entries to different users**: entries carry no audience field, and every user who adds the marketplace sees the whole catalog. Host separate marketplaces for separate audiences.
* **Mark a plugin deprecated**: there is no deprecation state. The option is to remove the entry, map its name to `null` in `renames`, and optionally set `forceRemoveDeletedPlugins`.
* **Turn on auto-update for your users**: each user turns it on under **Marketplaces** in `/plugin`, or an admin sets `autoUpdate` in managed settings. See [Turn on auto-update](#turn-on-auto-update).
* **Carry git credentials**: no marketplace field holds a git token. Access to a git-hosted marketplace or plugin follows the user's git setup, per [Grant access to a private marketplace](#grant-access-to-a-private-marketplace). For `archive` sources, an entry can set [`headers` or `headersHelper`](#authenticate-archive-downloads) instead.

## Next steps

* [Marketplace reference](/docs/en/plugins/marketplace-reference): `marketplace.json` fields, source types, and validation messages
* [Manage plugins for your organization](/docs/en/plugins/org): require, restrict, or seed your marketplace across your organization's machines
* [Plugin dependencies](/docs/en/plugins/dependencies): tag releases so plugins that depend on yours can resolve versions
* [Troubleshoot plugins](/docs/en/plugins/troubleshooting): the errors your users see when adding or updating from your marketplace