# Install and manage plugins
Source: https://code.claude.com/docs/en/plugins/install

Install Claude Code plugins from a marketplace on any surface you use, choose an install scope, and update or remove them later.

Installing a plugin adds its skills, agents, hooks, and MCP servers to Claude Code on your machine.

This page is for anyone using plugins on their own machine or account, whether in the terminal, the desktop app, an IDE, or a cloud session: it covers installing, choosing a scope, adding marketplaces, and keeping plugins updated.

> [!NOTE]
>
> These cases are covered on other pages:
>
> * **You use claude.ai chat or Cowork, not Claude Code**: see [Plugins on claude.ai and in Cowork](https://claude.com/docs/plugins/overview)
> * **Claude Code printed an error**: find it in [Troubleshoot plugins](/docs/en/plugins/troubleshooting)

Start with [Install a plugin](#install-a-plugin). If someone sent you an install command whose `@` name isn't `claude-plugins-official`, [add that marketplace](#add-a-marketplace) first.

## Install a plugin

As an example, this section installs [`commit-commands`](https://github.com/anthropics/claude-plugins-official/tree/main/plugins/commit-commands) from [Anthropic's official marketplace](/docs/en/plugins/anthropic-marketplaces), which adds commands for committing, pushing, and opening pull requests.

The same steps install any other plugin: substitute its name and its marketplace's name wherever `commit-commands` and `claude-plugins-official` appear. If that plugin comes from a different marketplace, [add the marketplace](#add-a-marketplace) first.

Pick the tab for where you run Claude Code.

> [tab] Terminal
>
> Start Claude Code with `claude` in your project. To install at [user scope](#choose-an-install-scope) without a confirmation step, type `/plugin install` with the plugin's name and marketplace, or pick the plugin from the command's suggestion list. Requires Claude Code v2.1.339 or later.
>
> ```text theme={null}
> /plugin install commit-commands@claude-plugins-official
> ```
>
> If installing the plugin runs a command, see [when the command runs without a prompt](/docs/en/plugins/host-marketplace#how-users-accept-a-headershelper-command). To review the plugin and choose a scope first, follow these steps:
>
> **1. Open the plugin's details with the install command**
>
> Run `/plugin install` with the plugin's name alone, without picking a suggestion. If several marketplaces list that name, check the **Marketplace** row in the details pane.
>
> ```text theme={null}
> /plugin install commit-commands
> ```
>
> To browse instead, run `/plugin` with no plugin name: the panel opens on the **Discover** tab, which lists the plugins from your marketplaces, and you can type to search, then press **Enter** on a plugin to open its details.
>
> **2. Review what the plugin adds**
>
> The details pane shows the plugin's description. It can also show:
>
> * **Will install**: the commands, agents, skills, hooks, and MCP and LSP servers the plugin adds.
> * **Last updated**: shown for a plugin in Anthropic's official marketplace.
> * **Context cost**: for a plugin in Anthropic's official marketplace, two token estimates. **Every turn** is what the plugin adds to each message you send, and **When invoked** is what its skills and agents add once Claude loads them. To see the estimates, open the plugin from the **Marketplaces** tab in `/plugin`.
>
> Plugins from a local or custom marketplace can show `Components will be discovered at installation` instead.
>
> A plugin can run hooks and MCP servers, so read the pane before you install. See [Plugin security and trust](/docs/en/plugins/security).
>
> **3. Choose a scope**
>
> Select one of the three install options:
>
> * **Install for you (user scope)**: you get the plugin in every project on this machine
> * **Install for all collaborators on this repository (project scope)**: it's enabled for everyone who works in this repository
> * **Install for you, in this repo only (local scope)**: you get it in this repository only
>
> [Choose an install scope](#choose-an-install-scope) says which settings file each one writes to and which applies when the same plugin is set at more than one.
>
> After you select a scope, Claude Code installs the plugin, then prints an install summary.
>
> **4. Read the install summary**
>
> The end of the summary tells you whether the plugin is usable in this session yet:
>
> * **Active now**: `Plugin is now active.`
> * **Active, but a server needs setup**: `Plugin is now active.` is followed by a note that starts `Its bundled MCP server needs`. The plugin's [bundled MCP server](/docs/en/plugins/components#include-a-packaged-mcpb-server) can't start until you set its options. Select the plugin on the **Installed** tab in `/plugin` and choose **Configure**.
> * **Reload needed**: `Run /reload-plugins to apply.` The panel closes and Claude Code runs that reload for you. If the reload would [invalidate the prompt cache](/docs/en/prompt-caching#enabling-or-disabling-a-plugin), it warns and leaves the plugin pending instead. Run `/reload-plugins --force` to activate it anyway, which costs one uncached request.
> * **Load error**: the summary includes `The plugin couldn't` or `Part of the plugin didn't load`. Open the **Errors** tab in `/plugin` for the reason, then see [After install: plugin not working](/docs/en/plugins/troubleshooting#plugin-installed-but-not-working).
>
> **5. Confirm the plugin works**
>
> Type `/` and look for the plugin's skills under its name, in the form `/<plugin>:<skill>`. For `commit-commands`, `/commit-commands:commit` appears. Two other places list the plugin too:
>
> * Open the **Installed** tab in `/plugin`, which lists the plugin with its scope.
> * In your shell, run `claude plugin list`, which prints the same list with `Version`, `Scope`, and `Status` lines.
>
> If `/commit-commands:commit` doesn't appear, see [After install: plugin not working](/docs/en/plugins/troubleshooting#plugin-installed-but-not-working).
>
> Installing from any other marketplace requires one extra step first: [add the marketplace](#add-a-marketplace). Claude Code adds Anthropic's official marketplace for you the first time you start an interactive terminal session, which is why the example skips that step. If you found a plugin on [claude.com/marketplace](https://claude.com/marketplace), its **Claude Code** button copies the install command in its [shell form](#install-from-your-shell), `claude plugin install <name>@claude-plugins-official`.

> [tab] Desktop app
>
> In a local or SSH session in the desktop app's **Code** tab:
>
> **1. Open the plugin browser**
>
> Click the **+** button next to the prompt box and select **Add plugins**. If the **+** menu shows **Plugins** instead of **Add plugins**, select **Plugins**, then **Browse plugins**. If **Browse plugins** is missing, select **Manage plugins**. The plugin browser opens with the plugins from your marketplaces.
>
> **2. Select the plugin**
>
> Find `commit-commands` and select it.
>
> **3. Choose a scope**
>
> Choose a [scope](#choose-an-install-scope): your user account, this project, or local-only.
>
> To enable, disable, or uninstall a plugin later, see [Install plugins in the desktop app](/docs/en/desktop#install-plugins).

> [tab] VS Code
>
> In the Claude Code panel in VS Code:
>
> **1. Open Manage plugins**
>
> Type `/plugins` in the prompt box to open **Manage plugins**.
>
> **2. Install the plugin**
>
> On the **Plugins** tab, search for `commit-commands` and click **Install**. If the tab lists no plugins, add `anthropics/claude-plugins-official` on the **Marketplaces** tab first.
>
> **3. Choose a scope**
>
> Choose a [scope](#choose-an-install-scope): **Install for you**, **Install for this project**, or **Install locally**.
>
> To configure, turn off, or uninstall a plugin later, see [Manage plugins in VS Code](#manage-plugins-in-vs-code).

> [tab] Cloud session
>
> To use a plugin in a [cloud session](/docs/en/cloud-environments), add it to your claude.ai account at [claude.ai/customize/plugins](https://claude.ai/customize/plugins), then start a new session. You can [pick a listed plugin, add a marketplace, or upload a plugin](https://claude.com/docs/plugins/overview#find-and-add-a-plugin). On Team and Enterprise plans, an [Owner](/docs/en/server-managed-settings#access-control) controls which of these you can use. For a self-hosted environment, see [what differs on Amazon Bedrock or Google Cloud's Agent Platform](/docs/en/self-hosted-environments-configuration#what-differs-from-sessions-on-the-anthropic-api).
>
> Plugins you install on your computer at user or local scope aren't available in cloud sessions. For plugins your organization distributes through managed settings, see [Manage plugins for your organization](/docs/en/plugins/org). For the rest of your setup, see [What carries over from your setup](/docs/en/cloud-environments#what-carries-over-from-your-setup).

### Choose an install scope

You can enable a plugin for yourself, for everyone in a repository, or for yourself in one repository. Each scope records the plugin in its own settings file:

* **User scope**: the plugin is enabled for you in every project on this machine. The entry goes in `enabledPlugins` in `~/.claude/settings.json`.
* **Project scope**: the plugin is enabled for everyone who works in this repository. The entry goes in `.claude/settings.json`, which you commit. Committing that entry turns the plugin on for your collaborators but doesn't download it to their machines. Each collaborator also runs `claude plugin install <name>@<marketplace> --scope project` once per clone; see [Enabled in project settings but not installed](/docs/en/plugins/loading#enabled-in-project-settings-but-not-installed).
* **Local scope**: the plugin is enabled for you in this repository only. The entry goes in `.claude/settings.local.json`.

Some plugins are set by their author to start turned off, through the [`defaultEnabled`](/docs/en/plugins/manifest-reference#defaultenabled) field. Such a plugin is installed but stays off until you turn it on with `claude plugin enable <name>` in your shell, or from the **Installed** tab of `/plugin` in a session.

When the same plugin is set at several scopes, the local setting overrides the project setting, and the project setting overrides the user setting. See [Find where a plugin is enabled](/docs/en/plugins/loading#find-where-a-plugin-is-enabled) for the full rule.

The terminal, the desktop app's local sessions, and the VS Code extension on one computer read the same settings files, so a plugin you install at user scope in any of them is available in the other two.

### JetBrains, non-interactive runs, and the Agent SDK

Some places you run Claude Code have no plugin browser of their own:

* **JetBrains IDEs**: the JetBrains plugin runs Claude Code in the IDE's terminal, so use the **Terminal** tab's steps there.
* **`claude -p`**: `/plugin` doesn't run, and Claude replies `/plugin isn't available in this environment.` Plugins you already installed do load. Install and manage them from your shell with [`claude plugin` commands](#install-from-your-shell).
* **Agent SDK**: load plugins through the SDK's plugin option. See [Load plugins in the Agent SDK](/docs/en/agent-sdk/plugins).

If Claude Code reports that a plugin enabled in the repository's `.claude/settings.json` isn't installed, see [Enabled in project settings but not installed](/docs/en/plugins/loading#enabled-in-project-settings-but-not-installed).

> [!TIP]
>
> If you're a plugin author testing a copy of your plugin on disk, start Claude Code from your shell with `--plugin-dir` to load it for one session instead of installing it. See [Flags that load a plugin for one session](/docs/en/plugins/cli-reference#flags-that-load-a-plugin-for-one-session).

### Plugins from your claude.ai account

Your claude.ai account is a separate source of plugins, alongside the marketplaces you install from:

* **What arrives**: every plugin you turn on for your claude.ai account, and every plugin your organization turns on for its members. In a terminal session they sync in the background each time you start Claude Code while signed in with that account; in Cowork sessions they download when the session starts.
* **Where you see them**: in `/plugin`, and in `claude plugin list` under the ID `<name>@synced`. You can turn one off at your own scope unless your organization requires it.
* **What doesn't go the other way**: plugins you install with `/plugin` or `claude plugin install` stay on this machine and aren't added to your claude.ai account.

For sync timing, sign-in requirements, and turning sync off, see [Plugins synced from claude.ai](/docs/en/plugins/loading#synced-plugins).

### Install from your shell

Run `claude plugin install` in your shell to install a plugin without starting a Claude Code session, for example from a setup script.

* **Scope**: user scope by default. Pass `--scope project` or `--scope local` to change it.
* **Loading the plugin**: start a new session, or run `/reload-plugins` in a session that's already open.
* **The marketplace on a new machine**: on a machine where no one has opened an interactive Claude Code session yet, the official marketplace isn't registered, so a script that installs from it runs `claude plugin marketplace add anthropics/claude-plugins-official` before the install. See [Add and install from your shell](#add-and-install-from-your-shell).

```bash theme={null}
claude plugin install formatter@your-org --scope project
```

In a terminal, the command prints `Installed plugin: formatter@your-org (scope: project)` when it finishes.

Some plugins install by running a command that their marketplace names, called a [`command` source](/docs/en/plugins/marketplace-reference#command-plugin-source). `claude plugin install` shows you that command and asks you to accept it before it runs. A script has no one to answer that prompt, so pass `--yes` there to accept it.

For the other `claude plugin install` flags, see [plugin install](/docs/en/plugins/cli-reference#plugin-install).

## Add a marketplace

You only need this section when the plugin you want isn't in Anthropic's official marketplace, for example one a coworker published.

A marketplace is a catalog of plugins, and Claude Code has to know about a marketplace before you can install from it. You add a marketplace once. After that, its plugins appear on the **Discover** tab and install with `/plugin install <plugin>@<marketplace>` in a session or `claude plugin install <plugin>@<marketplace>` in your shell, where `<marketplace>` is the name the marketplace registered under. To do both in one step, see [Add a marketplace and install in one command](#add-a-marketplace-and-install-in-one-command).

In a Claude Code session, run `/plugin marketplace add` followed by the marketplace's source: a GitHub repository, a git repository on any host, a local directory or file, or a hosted `marketplace.json`.

| Source | What you type | Example |
| :- | :- | :- |
| GitHub repository | `owner/repo`. Add `#ref` to pin a branch or tag. | `/plugin marketplace add anthropics/claude-plugins-official`, or `/plugin marketplace add your-org/plugins#v1.2.0` to pin the `v1.2.0` tag |
| Git repository on any host | The full clone URL. Add `#ref` to pin a branch or tag. | `/plugin marketplace add https://gitlab.example.com/your-group/your-marketplace.git#v1.0.0` |
| Local directory or file | A relative or absolute path to a directory that holds `.claude-plugin/marketplace.json`, or to the JSON file itself. Start a relative path with `./` or `../`, because Claude Code reads a bare `name/name` as a GitHub repository. | `/plugin marketplace add ./my-marketplace` |
| Hosted `marketplace.json` | Its `https://` URL | `/plugin marketplace add https://example.com/marketplace.json` |

From your shell, `claude plugin marketplace add` takes the same sources.

> [!TIP]
>
> `/plugin market` also works as a shorter form of `/plugin marketplace`.

Include the `https://` prefix on every URL, or use the `git@host:path` form for SSH. If you type a bare `gitlab.example.com/your-group/your-marketplace.git`, Claude Code reads it as GitHub `owner/repo` shorthand and rejects it.

To confirm the add worked, run `/plugin` in a Claude Code session and look for the marketplace on the **Marketplaces** tab. If the add fails, match the error message in [Troubleshoot plugins](/docs/en/plugins/troubleshooting#add-a-marketplace).

### Add a marketplace and install in one command

To install a plugin from a marketplace you haven't added yet, name the marketplace source with `--marketplace` on the install command, in a session or from your shell. The source takes [the same forms as `/plugin marketplace add`](#add-a-marketplace), such as GitHub `owner/repo`, a git URL, or a local path. Give the plugin name by itself, without an `@marketplace` suffix.

#### Add and install in a session

Run `/plugin install` in a Claude Code session with the plugin and the source. Requires Claude Code v2.1.275 or later. In a session, the source can't contain spaces.

```text theme={null}
/plugin install deploy-helper --marketplace your-org/plugins
```

On v2.1.339 or later, if you type the command with a git address such as `owner/repo`, the plugin installs at user scope without a confirmation step. On earlier versions, or with a local path or a hosted `marketplace.json` URL, you confirm a marketplace you haven't added yet. Then you choose an [install scope](#choose-an-install-scope) in the plugin's details.

#### Add and install from your shell

In your shell, without starting a session, run `claude plugin install` with the plugin and the source. Requires Claude Code v2.1.292 or later.

```bash theme={null}
claude plugin install deploy-helper --marketplace your-org/plugins
```

The shell command adds the marketplace without a confirmation step. A marketplace you've already added from that source is reused. A new one is added under the same [organization policy checks](/docs/en/plugins/org#restrict-what-users-can-install) as `claude plugin marketplace add`, and is declared in your user settings even when you pass `--scope project`.

If you haven't added that marketplace yet, your terminal shows `Added marketplace: <name> (declared in user settings)`, and the command then [installs the plugin](#install-from-your-shell).

### Install from a git address

To install a plugin straight from its git repository, run `/plugin install` with the repository's address in a terminal session. Use a GitHub `owner/repo`, an `https://` clone URL without a username, or a `git@` address. Claude Code installs without a confirmation step, so clone the repository and [read the plugin's source](/docs/en/plugins/security#review-a-plugin-before-you-install) first. Requires Claude Code v2.1.337 or later.

Type `/plugin install` yourself, then type or paste the address, as in this example:

```text theme={null}
/plugin install your-org/deploy-helper
```

When the repository holds one plugin, Claude Code installs it at [user scope](#choose-an-install-scope) and runs `/reload-plugins`. With several plugins, you see their names. Install one with `/plugin install <plugin>@<marketplace>`.

### Add a private marketplace

A private marketplace is one in a repository you need credentials to clone, on GitHub or any other git host. You add it with the same `/plugin marketplace add` or `claude plugin marketplace add` command as a public one. Claude Code clones it with the git credentials already on your machine and never prompts, so each way of connecting has a requirement:

* **HTTPS**: your git credential helpers apply, so access you set up with `gh auth login`, the macOS Keychain, or `git-credential-store` works. Git's prompts and askpass programs are off, including one set in `GIT_ASKPASS`, so the clone fails instead of prompting when git would have to ask for a credential.
* **SSH**: the host must already be in your `known_hosts` file and the key must work without a passphrase prompt. If your git setup names an SSH program in `GIT_SSH_COMMAND`, `GIT_SSH`, or your git config's `core.sshCommand`, Claude Code runs that program.
* **GitHub `owner/repo` shorthand**: Claude Code checks whether your SSH key authenticates to `github.com`, then clones over SSH if it does and over HTTPS if it doesn't. Set [`CLAUDE_CODE_PLUGIN_PREFER_HTTPS=1`](/docs/en/env-vars#variables) to skip that check and always clone over HTTPS.

The same credentials apply when you run `/plugin install`, `/plugin marketplace update`, and `claude plugin update`.

On a GitHub Enterprise Server host, see [Plugin marketplaces on GHES](/docs/en/github-enterprise-server#plugin-marketplaces-on-ghes) for the credentials each operation needs.

If your organization registers the marketplace for you through managed settings, you don't add it yourself. See [Pre-install and require plugins](/docs/en/plugins/org#pre-install-and-require-plugins).

### Add a marketplace from claude.ai

In terminal sessions where [plugins sync from your claude.ai account](/docs/en/plugins/loading#synced-plugins), claude.ai can also list plugin marketplaces for you, such as your organization's plugin library and your own claude.ai uploads. You add one of these by its name rather than by a source. Adding a marketplace from claude.ai requires Claude Code v2.1.273 or later.

Add a claude.ai marketplace from the `/plugin` panel or from your shell:

* **Inside a session**: run `/plugin` and go to the **Marketplaces** tab, which lists the marketplaces from claude.ai. Select one there to add it.
* **From your shell**: run `claude plugin marketplace list`, which prints them in a `From claude.ai:` section. Then run `claude plugin marketplace add` with the `--claudeai` flag and the name shown in the list.

For example, this command adds a marketplace named `claudeai-organization-library`:

```bash theme={null}
claude plugin marketplace add --claudeai claudeai-organization-library
```

Claude Code registers the marketplace under a local name that starts with `claudeai-`, derived from the name that claude.ai lists it under. For example, a marketplace listed as "Organization library" becomes `claudeai-organization-library`. Install its plugins by that name, for example with `claude plugin install <plugin>@claudeai-organization-library`.

If you sign out, or sign in to a different claude.ai organization, the marketplace stays configured but shows no plugins, and the plugins you already installed from it keep loading.

The `From claude.ai:` section can also list git-based marketplaces shared through claude.ai, and it prints a source for each of those. Add them by that source as in [Add a marketplace](#add-a-marketplace), not with `--claudeai`.

## Manage installed plugins

The **Installed** tab in `/plugin` lists your plugins with actions to enable, disable, update, or uninstall each one. In a Claude Code session, run `/plugin` and press **Tab** to reach it, or run `/plugin enable`, `/plugin disable`, or `/plugin uninstall` to open the panel and make that change there.

Disabled plugins other than your favorites are grouped under a collapsed header at the bottom of the list. Use these keys on the list:

* Type to filter by name or description.
* Press **Space** to enable or disable the selected plugin, and **f** to favorite it.
* Press **Enter** to open a plugin's details.

A plugin's details menu offers **Disable plugin** or **Enable plugin**, **Update now**, and **Uninstall**. Two more items appear for plugins that take settings, and a plugin can show both:

* **Configure options**: shown when the plugin's manifest declares [`userConfig` options](/docs/en/plugins/manifest-reference#user-configuration) you can change. Opens the dialog for those options
* **Configure**: shown when a marketplace plugin includes a [bundled MCP server](/docs/en/plugins/components#include-a-packaged-mcpb-server). Sets that server's own `user_config` settings

The tab can also show plugins at **Managed** scope. Your organization installed those through [managed settings](/docs/en/settings#settings-files), and you can't enable, disable, or uninstall them here.

For a synced plugin that your organization requires on claude.ai, see [Manage plugins synced from claude.ai](#manage-plugins-synced-from-claude-ai).

When you close the `/plugin` panel with pending changes you made in it, Claude Code runs `/reload-plugins` for you to apply them. If the reload would [invalidate the prompt cache](/docs/en/prompt-caching#enabling-or-disabling-a-plugin), it warns and leaves the changes pending instead. Run `/reload-plugins --force` to apply them anyway.

### Manage plugins synced from claude.ai

The **Installed** tab in `/plugin` also lists the [plugins synced from your claude.ai account](/docs/en/plugins/loading#synced-plugins). Synced plugins appear in terminal sessions on Claude Code v2.1.273 or later.

* **Enable or disable**: use the **Installed** tab, unless your organization marked the plugin as required.
* **Remove**: turn the plugin off on claude.ai.

When Claude Code syncs an added or removed plugin into an interactive session, you can see `Plugins changed. Run /reload-plugins to activate.` in that session. Run `/reload-plugins` there to load the change, or leave it for the next time you start Claude Code.

### Uninstall a plugin the project enables

When you choose **Uninstall** for a plugin that this repository's `.claude/settings.json` enables, whether from the **Installed** tab or with `/plugin uninstall`, Claude Code asks whether to disable it for you or uninstall it for everyone:

* **Disable for me**: Claude Code writes `false` for the plugin in your `.claude/settings.local.json` and leaves it installed for the project.
* **Uninstall for everyone**: Claude Code removes the plugin from the shared `.claude/settings.json`.

### See what an installed plugin adds to your sessions

In your shell, run `claude plugin details <name>` for an installed plugin. The `Always-on` line is the number of tokens the plugin adds to every session where it's enabled, and the per-component rows show which skill or agent contributes most. For the full output and what each figure means, see [Measure what a plugin costs](/docs/en/plugins/measure#measure-what-a-plugin-costs).

### Find plugins you no longer use

On the **Installed** tab in `/plugin`, check the [**Not used recently** header](/docs/en/plugins/measure#not-used-recently-in-/plugin) for unused plugins that still add startup and context cost, then disable or uninstall them.

### Plugins with dependencies

A plugin can declare other plugins that it depends on. When you install, disable, or uninstall such a plugin from a marketplace, Claude Code acts on those dependencies too:

* **Install**: Claude Code also installs and enables the plugin's declared dependencies at the same scope. The success message lists them.
* **Enable**: Claude Code also enables the plugin's dependencies that are installed but disabled. If a declared dependency isn't installed, the enable fails and the message tells you to install it first.
* **Disable**: when another enabled plugin still needs the one you named, Claude Code refuses and prints a chained command that disables both in the right order.
* **Uninstall**: auto-installed dependencies stay until you run `claude plugin prune` in your shell; see [plugin prune](/docs/en/plugins/cli-reference#plugin-prune).

If you loaded the plugin with `--plugin-dir` instead, see [Test a plugin and its dependency locally](/docs/en/plugins/dependencies#test-a-plugin-and-its-dependency-locally).

### Manage plugins from your shell

You can also manage plugins without starting a Claude Code session. In your shell, run `claude plugin install`, `enable`, `disable`, or `uninstall` as ordinary terminal commands; they change the same settings the `/plugin` panel does. Each takes `--scope` to target one scope, and uses a default scope when you omit it:

* `enable` and `disable` act on the most specific scope whose settings already list the plugin.
* `install` and `uninstall` act on user scope.

For example, these commands disable and re-enable a plugin, then uninstall it at project scope:

```bash theme={null}
claude plugin disable formatter@your-org
claude plugin enable formatter@your-org
claude plugin uninstall formatter@your-org --scope project
```

## Keep plugins updated

Plugins update automatically when the marketplace they came from has auto-update turned on. After a session starts, Claude Code refreshes those marketplaces and updates the on-disk copies of the plugins you installed from them.

To load the new versions in a running session, run [`/reload-plugins`](/docs/en/plugins/cli-reference#reload-plugins). Otherwise, they load by the next time you start Claude Code.

These are the auto-update defaults for each kind of marketplace:

* **On by default**: `claude-plugins-official` and the other [official marketplace names](/docs/en/plugins/security#official-marketplace-names) except `knowledge-work-plugins` and `first-party-plugins`, plus [marketplaces added from claude.ai](#add-from-claude-ai).
* **Off by default**: most other marketplaces, including the community marketplace, third-party marketplaces, and local development marketplaces.

For when auto-update runs, which plugins it skips, and the environment variables that turn it off, see [When auto-update runs](/docs/en/plugins/loading#when-auto-update-runs).

### Turn auto-update on or off for a marketplace

In a Claude Code session, run `/plugin` and go to the **Marketplaces** tab. Select the marketplace to open its menu, then turn auto-update on or off.

### Update plugins now

To update one plugin, open it on the **Installed** tab in `/plugin` during a session and select **Update now**, or run `claude plugin update <plugin>@<marketplace>` in your shell.

There's no command that updates every plugin at once. To update the plugins you installed from one marketplace at once, go to the **Marketplaces** tab in `/plugin`, select the marketplace, and choose **Update marketplace**. That refreshes the marketplace's listing, updates the plugins you installed from it, and reports any plugin it left for you to update yourself. A plugin with a [`command` source](/docs/en/plugins/marketplace-reference#command-plugin-source) or with a marketplace entry that sets a `headersHelper` command isn't updated this way, so you update it from its view on the **Installed** tab or with `claude plugin update <plugin>@<marketplace>`.

If you run `claude plugin marketplace update` in your shell with no name, it refreshes every marketplace's listing but leaves your installed plugins at their current versions.

### Auto-update from a private marketplace

For a private marketplace, see [What background auto-update does with credentials](/docs/en/plugins/host-marketplace#what-background-auto-update-does-with-credentials) for how background auto-updates authenticate over SSH and HTTPS, and [Troubleshoot plugins](/docs/en/plugins/troubleshooting#add-a-marketplace) for the messages you see when they fail.

## Manage marketplaces

The **Marketplaces** tab in `/plugin` lists every marketplace you registered, along with its source. Select one to browse its plugins, update its listing, turn auto-update on or off, or remove it.

You can also list, update, and remove marketplaces with commands, from your shell or inside a session:

| Action | In your shell | Inside a session |
| :- | :- | :- |
| List marketplaces | `claude plugin marketplace list` | `/plugin marketplace list` |
| Update a marketplace's listing | `claude plugin marketplace update <name>` | `/plugin marketplace update <name>` |
| Remove a marketplace | `claude plugin marketplace remove <name>` | `/plugin marketplace remove <name>` |

Removing a marketplace can [uninstall the plugins you installed from it](/docs/en/plugins/cli-reference#plugin-marketplace-remove). The **Remove marketplace** option in the **Marketplaces** tab lists those plugins before you confirm.

## Manage plugins in VS Code

To manage plugins in the [VS Code extension](/docs/en/vs-code), type `/plugins` in the prompt box to open the plugins dialog. Changes you make there apply to the sessions open in that VS Code window.

### Configure a plugin in VS Code

After you install a plugin from the VS Code extension's [plugins dialog](#manage-plugins-in-vs-code), a form asks for the plugin's required [configuration options](/docs/en/plugins/components#user-configuration) that aren't set yet and have no default. To set or change any option, click the **Configure options** gear icon on the plugin's row. If the row has a **More actions** (three dots) button instead, select **Configure options** from its menu.

Sensitive text fields are masked, and a secret you saved earlier shows **(unchanged)**. Leave the field blank to keep the saved value. After you save changes in the form that **Configure options** opens, the open sessions reload their plugins and the plugins dialog shows **Restart Claude to apply plugin changes**.

### Turn off or uninstall a plugin in VS Code

To turn a plugin off in VS Code, type `/plugins` in the prompt box and use the toggle on its row in the **Plugins** tab. If your project's shared `.claude/settings.json` turns the plugin on, the VS Code extension asks first. Select **Disable for me** to turn it off only for you, or **Disable for everyone** to change that file.

How you uninstall a plugin from the [scope](#choose-an-install-scope) shown on its row depends on the [**New Look** setting](/docs/en/vs-code-settings#turn-the-new-look-on-or-off):

* **Setting on**: select **More actions > Uninstall** on the row
* **Setting off**: click the trash icon on the row

### Manage marketplaces in VS Code

To add, update, or remove a marketplace in VS Code, type `/plugins` in the prompt box and open the **Marketplaces** tab:

* Enter a GitHub repository, URL, or local path to add a marketplace
* Click the refresh icon to update a marketplace's plugin list
* Click the trash icon to remove a marketplace. Before you confirm, check the installed plugins the prompt names, because removing the marketplace can [uninstall them](#manage-marketplaces)

## Next steps

* [Anthropic's marketplaces](/docs/en/plugins/anthropic-marketplaces): where to browse the official marketplace's plugins
* [Plugin loading reference](/docs/en/plugins/loading): why a plugin loaded, didn't load, or didn't change after an update
* [Plugin security and trust](/docs/en/plugins/security): what to review before you install a plugin from a marketplace you don't know
* [Troubleshoot plugins](/docs/en/plugins/troubleshooting): install and marketplace error messages with their fixes
* [Create a plugin](/docs/en/plugins/create): build your own