# Plugin loading reference
Source: https://code.claude.com/docs/en/plugins/loading

Trace where Claude Code loads each plugin from, which settings file decides whether it loads, and why an update changed nothing.

Use this page when a plugin didn't load, loaded a different copy than you expected, or didn't pick up an update, and you want to see which source, settings scope, or file on disk decided that. It gives the rules Claude Code applies when a session starts and each time you run `/reload-plugins`. You can also ask Claude to read this page and diagnose your setup.

> [!NOTE]
>
> These cases are covered on other pages:
>
> * **Install, enable, disable, and update steps**: see [Install and manage plugins](/docs/en/plugins/install)
> * **You have a specific error message**: see [Troubleshoot plugins](/docs/en/plugins/troubleshooting)

Start with [Check which stage a plugin reached](#check-which-stage-a-plugin-reached) for the three stages an installed plugin passes through, or go to the section that matches what you're seeing:

* A plugin you turned off still loads: [Find where a plugin is enabled](#find-where-a-plugin-is-enabled)
* An update changed nothing: [Versions and updates](#versions-and-updates)
* You're looking at the files under `~/.claude/plugins/`: [Find plugins on disk](#find-plugins-on-disk)
* A `--plugin-dir` plugin didn't load, or a same-named plugin loaded instead: [Name conflicts](#name-conflicts)
* A plugin under `~/.claude/skills/` or `.claude/skills/` didn't load, and no error says why: [Skills-directory plugins blocked by managed settings](#skills-directory-plugins-blocked-by-managed-settings)

## Check which stage a plugin reached

An `enabledPlugins` entry becomes a plugin you can use in stages: your settings declare it, Claude Code fetches it to disk, and the running session loads it. When a plugin doesn't behave as a settings file suggests, check which stage it reached:

* **Declared, in settings**: `enabledPlugins` says which plugins should be on, and `extraKnownMarketplaces` says which marketplaces should exist. When you run `claude plugin marketplace add`, Claude Code writes the marketplace to `extraKnownMarketplaces` in your user settings as well as to disk
* **Fetched, on disk under `~/.claude/plugins/`**: the records of what Claude Code has fetched, and the fetched files themselves:
  * `known_marketplaces.json` records each marketplace Claude Code has fetched, with its `source`, `installLocation`, `lastUpdated`, and `autoUpdate`. There is one `known_marketplaces.json` per user, so a marketplace you add in one project is available in every project
  * `installed_plugins.json` records each install with its `scope`, `installPath`, and `version`
  * `cache/` holds the plugin files
* **Loaded, in the running session**: the plugin set Claude Code loaded at startup or at the last reload. After you install, update, enable, or disable a plugin outside the `/plugin` panel, run [`/reload-plugins`](/docs/en/plugins/cli-reference#reload-plugins) in the session or start a new session

### Plugins and marketplaces that aren't on disk at session start

Plugins load at session start from `installed_plugins.json` and the cache without using the network. After the session starts, Claude Code checks the declared marketplaces in the background:

* **A marketplace that settings declare but `known_marketplaces.json` lacks**: Claude Code clones the marketplace and can download enabled plugins that aren't cached yet. In an interactive session, Claude Code then reloads plugins
* **A declared marketplace whose source changed in settings**: Claude Code re-fetches it from the new source

If you see `Plugin "<name>" not cached at <path>` in the `/plugin` **Errors** tab, follow [the fix in Troubleshoot plugins](/docs/en/plugins/troubleshooting#plugin-not-cached-at).

## Find where a plugin came from

Every plugin has an id of the form `<name>@<origin>`, which is what you see in settings files and in `claude plugin list --json`. The part after `@` tells you where Claude Code found the plugin:

| ID ends in | How the plugin got there | How you turn it on or off |
| :- | :- | :- |
| `@<marketplace>` | You installed it from a marketplace you added | `"<name>@<marketplace>": true` or `false` under `enabledPlugins` in a settings file |
| `@inline` | You started Claude Code with `--plugin-dir` or `--plugin-url`, set [`CLAUDE_CODE_PLUGIN_DIRS`](/docs/en/env-vars#variables), or an Agent SDK app passed the `plugins` option. It loads for that session only | On for the session unless the manifest sets `defaultEnabled: false` or a settings file sets `"<name>@inline": false` |
| `@skills-dir` | You saved a plugin directory that has a `.claude-plugin/plugin.json` under `~/.claude/skills/` or the project's `.claude/skills/` | The manifest's `defaultEnabled`, unless a settings file sets `"<name>@skills-dir"` to `true` or `false` |
| `@synced` | You or your organization turned it on for your claude.ai account, and Claude Code [downloaded it](#synced-plugins) | On unless the manifest sets `defaultEnabled: false` [where that applies](#control-which-synced-plugins-load) or a settings file sets `"<name>@synced": false`. If your organization marks a plugin as required, disabling it yourself has no effect |
| `@builtin` | It's [built into Claude Code](/docs/en/plugins/mods/overview#mods-built-into-claude-code) | Enable or disable it in `/plugin`. You can't turn off some built-in plugins, such as the [built-in guard](/docs/en/plugins/mods/admin#know-what-happens-by-default) |

For a marketplace plugin, `<name>` is the entry name in `marketplace.json`; for `@inline` and `@skills-dir` it's the `name` in the plugin's manifest.

The origin names in this table are reserved, so no marketplace can be named `inline`, `skills-dir`, `synced`, or `builtin`.

### Entry name and manifest name

A marketplace plugin has two names, and they can differ:

* **The entry name in `marketplace.json`**: the install and enable key. It's what you write in `enabledPlugins`, what the cache directory is named after, and what `claude plugin list` shows
* **The `name` in the manifest**: what the plugin's components are namespaced under, and what [name conflicts](#name-conflicts) compare

### Plugins shared through a repository

To share a plugin through a repository, list it under `enabledPlugins` in `.claude/settings.json` or place it under `.claude/skills/`. Claude Code doesn't scan a project's `.claude/plugins/` directory.

An Anthropic-hosted cloud session doesn't add the marketplaces a repository lists under [`extraKnownMarketplaces`](/docs/en/settings-reference#extraknownmarketplaces), because that requires the workspace trust dialog, which the session doesn't show.

#### Trust check and component limits for repository plugins

A project-scope plugin is checked into the repository and reaches every collaborator who clones it. Because that content comes from the repository rather than from you, it loads only after the same trust check that applies to project allow rules in `.claude/settings.json`. Trusting a parent folder or running with `-p` isn't enough. Components that run code are restricted further:

* MCP servers it declares go through the [same per-server approval](/docs/en/mcp#project-scope) as a project `.mcp.json`
* MCP servers it declares as an [MCP bundle](/docs/en/plugins/manifest-reference#mcpservers), a `.mcpb` or `.dxt` file, or from a file outside the plugin directory are skipped. Declare them inline or in a `.mcp.json` inside the plugin directory
* [Background monitors](/docs/en/plugins/components#monitors) do not load

Neither the trust check nor these component limits apply to a plugin under your own `~/.claude/skills/`.

For how to write `--plugin-dir` and skills-directory plugins, see [Create plugins](/docs/en/plugins/create#develop-without-a-marketplace).

#### Check why a repository plugin didn't load

If a plugin in your repository's `.claude/skills/` doesn't load, check for these causes:

* **In a subdirectory**: a plugin at the repository root doesn't load. Claude Code reads the `.claude/skills/` of the session's [primary working directory](/docs/en/permissions#working-directories) and, unlike plain skills and commands, doesn't [search parent directories](/docs/en/skills#discovery-from-parent-and-nested-directories) for plugins. Launch from the repository root instead, or [move the session there with `/cd`](/docs/en/permissions#move-the-session-to-another-directory) on v2.1.246 or later
* **From the desktop app, in a worktree**: the plugin may load from the main checkout's `.claude/skills/` rather than the worktree's. See [Worktree sessions from the desktop app](/docs/en/worktrees#worktree-sessions-from-the-desktop-app)
* **In a folder you haven't trusted**: the plugin loads only after you accept the [workspace trust dialog](/docs/en/permissions#what-runs-before-you-trust-a-folder) for that folder
* **In an organization that manages Claude Code**: see [Skills-directory plugins blocked by managed settings](#skills-directory-plugins-blocked-by-managed-settings)

### Skills-directory plugins blocked by managed settings

If a plugin folder in `~/.claude/skills/` or a project's `.claude/skills/` didn't load, your administrator may have blocked it through [managed settings](/docs/en/managed-settings). These folders come from you or your repository rather than from a marketplace, so Claude Code skips them when your administrator sets one of these restrictions:

* **Customization locked to plugins**: [`strictPluginOnlyCustomization`](/docs/en/settings-reference#strictpluginonlycustomization) set to `true` or to an array naming one or more kinds of customization to lock. The whole plugin is skipped when any one kind is locked, such as `mcp`, whichever components it has.
* **Marketplace sources restricted**: a [`strictKnownMarketplaces`](/docs/en/settings-reference#strictknownmarketplaces) allowlist without a `{ "source": "skills-dir" }` entry, or a [`blockedMarketplaces`](/docs/en/settings-reference#blockedmarketplaces) list with one.

`/plugin` and `claude plugin list` show no plugin and no error for a skipped folder. Its `/<name>:<skill>` commands and agents are missing, as are its hooks and MCP servers.

Unless skills are among the locked kinds, a `SKILL.md` at the folder's root still loads as a plain skill. In that case `/<name>` keeps working, and the `/plugin` **Installed** tab lists that skill under **Skills**.

* **Confirm the cause**: run `/status` in a Claude Code session. If the `Setting sources` line lists `Enterprise managed settings`, ask your administrator whether one of these settings applies to you. If it doesn't, see [Check why a repository plugin didn't load](#check-why-a-repository-plugin-didnt-load) for other causes.
* **Load the whole plugin**: add it to a [marketplace](/docs/en/plugins/create-marketplace#create-a-marketplace) your organization allows and install it from there. To load it for one session instead, start `claude` from your shell with [`--plugin-dir`](/docs/en/plugins/cli-reference#flags-that-load-a-plugin-for-one-session) and the folder's path, which works unless your administrator has also turned off that flag.

### Plugins synced from claude.ai

A plugin you turn on for your claude.ai account also loads in Claude Code, alongside the plugins you install from marketplaces. That includes plugins your organization turns on for its members. Each of these plugins loads as `<name>@synced`, with no marketplace and no [install record](#check-which-stage-a-plugin-reached).

In terminal sessions, a synced plugin's skills, agents, hooks, MCP servers, and LSP servers all load, with the same trust as a marketplace plugin you installed.

For the components Cowork loads, see the [component support table](https://claude.com/docs/plugins/platform-support#compare-component-support-by-app) on claude.com.

Synced plugins load in Cowork sessions, cloud sessions, and terminal sessions where you sign in with your claude.ai account:

* **[Cowork](https://claude.com/product/cowork)**: Claude Code downloads them into the session's own environment when the session starts
* **[Cloud sessions](/docs/en/claude-code-on-the-web)**: they download when you start a session or Claude starts a thread in your [project](/docs/en/claude-projects). For a self-hosted environment, see [what differs on Amazon Bedrock or Google Cloud's Agent Platform](/docs/en/self-hosted-environments-configuration#what-differs-from-sessions-on-the-anthropic-api)
* **Terminal sessions**: each time you start Claude Code, it syncs once in the background, downloading new and updated plugins and removing the ones that you or your organization turned off. Syncing in terminal sessions requires Claude Code v2.1.273 or later

#### Sync timing in cloud Cowork sessions

If you turn a plugin on or off for your claude.ai account during a Cowork session that runs in the cloud, keep working in that session. If nothing has changed after a few messages, start a new session.

#### Sync timing in terminal sessions

Because the terminal sync runs in the background, it can finish after your session has started. When it adds or removes a synced plugin in an interactive session, you can see `Plugins changed. Run /reload-plugins to activate.` in that session. Run `/reload-plugins` there to load the change, or leave it for the next time you start Claude Code.

If you turn a plugin on or off for your claude.ai account during a terminal session, Claude Code downloads or removes it the next time you start Claude Code.

#### Sign-in requirements for terminal sync

To sync plugins from claude.ai in your terminal, sign in with your claude.ai account.

If you signed in with `/login` and your claude.ai plugins are missing, check for one of these sessions, where they don't sync or load:

* A session where `ANTHROPIC_AUTH_TOKEN`, `CLAUDE_CODE_OAUTH_TOKEN`, or an `apiKeyHelper` script supplies the credential in place of that sign-in
* A session that doesn't [fetch feature flags from Anthropic](/docs/en/env-vars#features-that-need-feature-flag-fetching), such as one where you set `CLAUDE_CODE_DISABLE_NONESSENTIAL_TRAFFIC`. If you set only `DISABLE_TELEMETRY` or `DO_NOT_TRACK`, plugins can still sync on v2.1.341 or later. Plugins don't sync if you also point `ANTHROPIC_BASE_URL` at a host other than Anthropic's
* A session in [bare mode](/docs/en/headless#start-faster-with-bare-mode) or one you start with `--safe-mode`
* A session you start with a [`--setting-sources`](/docs/en/cli-reference#cli-flags) list that leaves out `user`

If you signed in on an earlier version of Claude Code, that sign-in doesn't cover plugins until Claude Code renews it in the background. To get access sooner, run `/login` again. Plugin sync then starts the next time you start Claude Code.

#### Control which synced plugins load

You can turn synced plugins off one at a time, except a plugin your organization requires, or turn off every synced plugin:

* **One plugin**: `claude plugin disable <name>@synced` in your shell and the `/plugin` **Installed** tab in a session both save `"<name>@synced": false` in your user-level [`enabledPlugins`](/docs/en/settings-reference#enabledplugins). To keep the plugin out of a project's terminal sessions, set the same key in the project's committed `.claude/settings.json`
* **Every synced plugin, in a machine's terminal sessions**: set [`syncClaudeAiPlugins`](/docs/en/settings-reference#syncclaudeaiplugins) to `false` in your user settings, or your organization sets it in [managed settings](/docs/en/managed-settings). Claude Code stops downloading, and the next time you start it, it moves the plugins it already synced to `~/.claude/plugins/.trash/` and no longer loads them. If your organization turns off the **Plugins and skills** setting on claude.ai, plugins stop syncing too
* **A plugin your organization requires**: a plugin that your organization marks as required on claude.ai loads even if you disabled it earlier. `claude plugin disable` refuses it with `Plugin "<name>@synced" is required by your organization and can't be disabled here. Contact your admin to change it.`, and `claude plugin list` marks it `required by your org`

For removing a plugin on claude.ai, see [Manage installed plugins](/docs/en/plugins/install#manage-installed-plugins).

In a cloud Cowork session started from a claude.ai chat, Claude Code ignores [`defaultEnabled: false`](/docs/en/plugins/manifest-reference#defaultenabled) when it loads a synced plugin. To keep the plugin off there, [turn it off for your account on claude.ai](https://claude.com/docs/plugins/overview#manage-installed-plugins), unless your organization requires it.

## Find where a plugin is enabled

You can set an `enabledPlugins` entry in any of six sources. The table lists them from lowest precedence to highest, and who each one applies to. For the settings files themselves, see [Settings files and who they affect](/docs/en/settings#where-settings-live).

| Source | Where you set it | Reaches |
| :- | :- | :- |
| `--add-dir` | `.claude/settings.json` or `.claude/settings.local.json` in a directory you pass with `--add-dir` | This session only, and every other source overrides it. Can be [skipped until you save trust for the directory](#enabled-in-an-add-dir-directory-but-not-loaded) |
| `user` | `~/.claude/settings.json` | You, in every project |
| `project` | `.claude/settings.json` | Everyone who clones the repository |
| `local` | `.claude/settings.local.json` | You, in this repository only |
| `flag` | The `--settings` value you pass at launch | This session only |
| `managed` | [Managed settings](/docs/en/managed-settings) | Every user the policy covers. `true` force-enables and `false` blocks, and no other source overrides them |

These sources merge key by key. For each plugin id, the value that applies is the one from the highest-precedence source that mentions the id. A source that doesn't mention the id leaves the value from the lower-precedence source in effect.

### Disabled in user settings but still loads

If you set a plugin to `false` in `~/.claude/settings.json` and it still loads, a `true` in a higher-precedence source is overriding it. The plugin's row in `claude plugin list` and in `/plugin` shows `Disabled in ~/.claude/settings.json but still loads — project settings enable it, which overrides your user setting`. The message names the source that overrode you: `project`, `project, gitignored` for `.claude/settings.local.json`, `cli flag`, or `managed`.

To opt out of a project-enabled plugin on your machine, set the id to `false` in `.claude/settings.local.json`, which has higher precedence than the project file.

### Enabled in an `--add-dir` directory but not loaded

Until you save trust for the added directory, Claude Code skips its [`extraKnownMarketplaces`](/docs/en/permissions#what-runs-before-you-trust-a-folder) entries. In an interactive terminal session, it also skips `enabledPlugins` entries set to `true`. Answering the prompt that `--add-dir` shows doesn't save that trust. To save it, start a session in the directory and accept the [workspace trust dialog](/docs/en/permissions#project-allow-rules-and-workspace-trust). If no dialog appears, [set the trust key yourself](/docs/en/permissions#what-runs-before-you-trust-a-folder). The trust check requires Claude Code v2.1.319 or later.

> [!NOTE]
>
> A directory inside a [pull request worktree](/docs/en/worktrees#branch-from-a-pull-request) can be skipped even after you trust it, so pass your main checkout's copy to `--add-dir` instead.

Claude Code reads an `enabledPlugins` entry of `true` in one of the added directory's files only when that file's setting sources are on:

* **`.claude/settings.json`**: `project`
* **`.claude/settings.local.json`**: `project` and `local`

Check which setting sources the session loads. You set them with [`--setting-sources`](/docs/en/cli-reference#cli-flags). In the CLI, `user`, `project`, and `local` are all on by default.

For example, if you run `claude --setting-sources user --add-dir ./shared` in your shell, Claude Code reads neither file in `./shared`. Pass the flag for the file that holds the `true`:

* **`settings.json`**: `--setting-sources user,project`
* **`settings.local.json`**: `--setting-sources user,project,local`

### Enabled in project settings but not installed

By default, a plugin enabled only in your project's `.claude/settings.json` doesn't load at session start until you install it on your machine. With the marketplace on your machine when the session starts, the `/plugin` **Errors** tab shows a line ending in [`isn't installed here`](/docs/en/plugins/troubleshooting#plugin-is-enabled-in-project-settings-but-isnt-installed-here).

> [!NOTE]
>
> If the marketplace isn't on your machine yet, [add it](/docs/en/plugins/install#add-a-marketplace) before you install. Find its source in the `extraKnownMarketplaces` setting of `.claude/settings.json`, or ask the project's maintainer.

To install, run this in a shell from the project, using the plugin's key in `enabledPlugins`:

```shell theme={null}
claude plugin install <name>@<marketplace> --scope project
```

To load the plugin, run `/reload-plugins` in your session or start a new session. Repeat the install in each of your clones, or use `--scope user` to cover all your projects.

You can load a plugin without an install in these cases:

* **In a [seed directory](/docs/en/plugins/org#seed-containers-and-ci)**: you have nothing to run
* **Listed by a [relative path](/docs/en/plugins/marketplace-reference#plugin-sources) in a marketplace you added from a local path**: you have nothing to run, because the plugin loads at session start
* **Listed by a relative path, such as `./plugins/formatter`, in the `marketplace.json` of a git marketplace you've added**: run `/reload-plugins` to load it for the current session only. To load it for one [non-interactive `-p` run](/docs/en/headless), set [`CLAUDE_CODE_SYNC_PLUGIN_INSTALL=1`](/docs/en/env-vars).

Claude Code fetches a plugin with an external source only when one of these sources sets the plugin to `true`:

* Your user settings
* A `.claude/settings.local.json` that git doesn't track
* The `--settings` flag
* Managed settings

## Find plugins on disk

Claude Code keeps plugin files and state records under a plugins root, which is `~/.claude/plugins` unless you set [`CLAUDE_CODE_PLUGIN_CACHE_DIR`](/docs/en/env-vars). Every path in the table except `synced/` and `.trash/` is relative to that root. Those two stay under `~/.claude/plugins`.

| Path | What it holds |
| :- | :- |
| `cache/<marketplace>/<plugin>/<version>/` | One directory per installed version of a marketplace plugin. `<plugin>` is the marketplace entry name and `<version>` is the [resolved version](#versions-and-updates). `${CLAUDE_PLUGIN_ROOT}` points at this directory, so its path changes with every version |
| `data/<plugin-id>/` | The plugin's persistent directory, [named from its plugin ID](/docs/en/plugins/components#path-variables-and-persistent-data), created on first use, and kept across updates. `${CLAUDE_PLUGIN_DATA}` points at this directory. By default, Claude Code deletes it when you uninstall the plugin's only remaining installation. For `--keep-data` and the other cases where it's kept, see [plugin uninstall](/docs/en/plugins/cli-reference#plugin-uninstall) |
| `marketplaces/<name>/` | The clone or download of a marketplace added from GitHub, another Git host, or a URL. A marketplace added from a local `file` or `directory` source has no copy here, and its `installLocation` in `known_marketplaces.json` is the path you gave |
| `mcpb/` | The files Claude Code extracts from the [MCP bundles](/docs/en/plugins/components#include-a-packaged-mcpb-server) that plugins declare. Requires Claude Code v2.1.324 or later |
| `synced/` | The plugins Claude Code [synced from your claude.ai account](#synced-plugins) |
| `.trash/` | Plugins that the claude.ai sync removed, such as after you turn one off on claude.ai or stop syncing |
| `installed_plugins.json` and `known_marketplaces.json` | The records of what Claude Code has installed and which marketplaces it has fetched, described under [Check which stage a plugin reached](#check-which-stage-a-plugin-reached). A [marketplace hosted on claude.ai](/docs/en/plugins/install#add-from-claude-ai) is recorded in `known_marketplaces_claudeai.json` instead |
| `flagged-plugins.json` | Plugins Claude Code flagged as removed because their marketplace delisted them; see [Host a marketplace](/docs/en/plugins/host-marketplace) |
| `installed_plugins.set-aside.<date>.<hash>.json` and `installed_plugins.unreadable.<date>.<hash>.kept` | Dated copies Claude Code keeps before it drops install records that no version of Claude Code can use or rebuilds an unreadable `installed_plugins.json`. See [the recovery notes](/docs/en/plugins/troubleshooting#installed-plugins-json-could-not-be-read-and-was-rebuilt). They age out on the [`cleanupPeriodDays`](/docs/en/settings-reference#cleanupperioddays) schedule |

### In-place and copied plugins

Claude Code loads some plugins in place from where you keep them and copies the rest into the cache, according to their origin:

* **`--plugin-dir` and skills-directory plugins**: on your machine, the directory loads in place. A `--plugin-url` archive or a `--plugin-dir` `.zip` is extracted into a session temp directory first
* **Relative-path plugins in a marketplace you added from a local path**: the plugin loads in place from its path inside the marketplace folder. Your edits to the source directory take effect at the next session start or `/reload-plugins`, without a version bump. The plugin's hook processes and MCP and LSP servers receive a `CLAUDE_PLUGIN_ROOT` that points at the source directory
* **`command`-source plugins in [link mode](/docs/en/plugins/marketplace-reference#command-plugin-source)**: the directory that the command printed loads in place, through links in the cache entry
* **Every other marketplace plugin**: Claude Code copies the plugin into `cache/<marketplace>/<plugin>/<version>/` at install and loads that copy. Files outside the plugin directory aren't copied, so when a script inside a copied plugin reads a path above the plugin root, such as `../shared`, it doesn't find them

### Paths that escape the plugin directory

Whether a plugin loads in place or from a cached copy, Claude Code doesn't let it declare components outside its own directory. It rejects a component path that resolves outside the plugin root, whether the path is declared in `plugin.json` or in a marketplace entry:

* **A path that points outside the plugin as written**, such as `../shared-utils`
* **A symlink that leads outside the plugin**, other than [links between plugins within one marketplace](/docs/en/plugins/host-marketplace#share-files-within-a-marketplace-with-symlinks)
* **On macOS and Linux, a path that contains a backslash anywhere in it**, even when the path stays inside the plugin. Components declared with backslash paths therefore load on Windows only, so write component paths with forward slashes, such as `./commands/deploy.md`

A rejected path appears as a [`path escapes plugin directory`](/docs/en/errors#path-escapes-plugin-directory) error, and the plugin loads without that component.

### Cleanup of previous versions

When you update or uninstall a plugin, Claude Code writes an `.orphaned_at` marker into the previous version directory. A background cleanup removes that directory once the marker is at least 14 days old, and skips a version that it sees a session on the same machine still using.

The sweep runs only while `installed_plugins.json` records at least one install. After you uninstall your last plugin, orphaned directories stay until you install another.

### Node.js package dependencies

When Claude Code copies a plugin into the cache, it also installs the plugin's Node.js package dependencies there, so the plugin's hooks and MCP servers can load them.

This section covers the npm and Bun packages a plugin declares in its own `package.json`. For plugins that depend on other plugins, see [plugin dependency versions](/docs/en/plugins/dependencies).

#### When the dependency install runs

Claude Code installs the dependencies into the copied version directory each time it creates one:

* When you install a plugin
* When Claude Code updates a plugin to a new version
* At session start when an enabled plugin isn't cached yet, such as on a new machine

For a relative-path plugin [loaded in place](#in-place-and-copied-plugins) from a marketplace you added from a local path, Claude Code doesn't install the dependencies into the source directory. Install them there yourself, or from a hook into [`${CLAUDE_PLUGIN_DATA}`](/docs/en/plugins/components#path-variables-and-persistent-data).

The install runs only when the plugin's root directory contains both a `package.json` and a supported lockfile.

The lockfile decides which package manager Claude Code runs:

| Lockfile | Package manager |
| :- | :- |
| `bun.lock` | Bun |
| `npm-shrinkwrap.json` or `package-lock.json` | npm |

If a plugin contains more than one of these lockfiles, Claude Code uses the first match, checking in order: `bun.lock`, `npm-shrinkwrap.json`, `package-lock.json`.

Claude Code skips the install in these lockfile cases:

* **`bun.lockb`**: Bun's binary lockfile can't be checked. Ship a text `bun.lock` or an npm lockfile instead
* **`yarn.lock` or `pnpm-lock.yaml`**: replace it with an npm lockfile
* **A lockfile in a format Claude Code doesn't read**: an npm lockfile needs a `lockfileVersion` of `2` or `3`, which npm 7 or later writes, and a `bun.lock` needs a `lockfileVersion` no higher than `2`

Include an npm lockfile to reach the most users. Claude Code runs the matched lockfile's package manager from the user's PATH and doesn't try the other lockfile instead if that package manager is missing.

For a plugin distributed through an npm source, use `npm-shrinkwrap.json`, because npm excludes `package-lock.json` from published packages.

#### Limits on the dependency install

Claude Code constrains this dependency install so that no code from the plugin or its packages executes during it, and bounds how long it can run:

* **Registry packages only**: every dependency must be a registry package pinned in the lockfile to an exact version. A plugin with a git, GitHub, folder, workspace, or linked dependency gets no install.
* **`https` downloads**: a download link in the lockfile must use `https`, unless it points at the installing user's own default npm registry.
* **A separate install folder**: the package manager runs in a folder of its own that holds only a copy of the checked dependency list, so npm and Bun don't read the plugin's `.npmrc`, `.env`, or `bunfig.toml`. When the install succeeds, Claude Code moves the resulting `node_modules` into the plugin.
* **Frozen resolution**: the install uses exactly the versions the lockfile pins, and Claude Code skips it when `package.json` and the lockfile don't list the same dependencies
* **No lifecycle scripts**: `--ignore-scripts` keeps `preinstall`, `install`, and `postinstall` scripts from running, so dependencies that build native modules in those scripts download but don't compile during this install
* **No overrides or patches**: a plugin whose `package.json` sets npm `overrides` gets no install from an npm lockfile, and a plugin that sets Bun `patchedDependencies` gets no install from `bun.lock`
* **60-second timeout**: Claude Code stops an install that runs longer and treats it as failed

Claude Code fetches an npm-source plugin before this dependency install, and none of the package's own install scripts run during the fetch. See [npm plugin source](/docs/en/plugins/marketplace-reference#npm-plugin-source).

You can't turn the automatic install off. No setting or environment variable disables it.

In restricted networks, see the [network access requirements](/docs/en/network-config#network-access-requirements) for the hosts to allow.

#### When the dependency install fails or is skipped

If the install fails or is skipped, the plugin still loads, but the parts of it that need the missing packages may not work.

`/plugin` and `claude plugin list` show a note on an enabled plugin whose cached copy has a lockfile and a `package.json` that lists runtime dependencies, but no `node_modules` directory. The note says whether the install didn't finish or can't run for this plugin. See [the troubleshooting entry](/docs/en/plugins/troubleshooting#the-packages-it-lists-are-not-installed) for what to do about each.

When the automatic install can't provide a dependency, install it from a hook into the [persistent data directory](/docs/en/plugins/components#path-variables-and-persistent-data). That includes packages that need their lifecycle scripts to build, Python dependencies, plugins locked with Yarn or pnpm, and dependencies that aren't registry packages, such as git dependencies.

## Versions and updates

If a plugin's author pushed new commits and `claude plugin update` prints `<name> is already at the latest version (<version>).`, the version Claude Code computes for the plugin is unchanged, so the plugin's files on disk don't change.

Claude Code computes a version for every plugin it installs, and that version is how it detects an update. `claude plugin update` and background auto-update compute the version again and don't replace the cached copy when it matches what `installed_plugins.json` records. An update that you start can still [retry an unfinished dependency install](/docs/en/plugins/troubleshooting#the-packages-it-lists-are-not-installed) in that copy.

The version also names the plugin's cache directory.

A manifest that pins `"version"` is one way the computed version stays the same across commits. See [How Claude Code computes the version](#how-claude-code-computes-the-version) for the resolution order.

A plugin [loaded in place](#in-place-and-copied-plugins) from a marketplace you added from a local path loads its current source files at every session start, whatever its version string says. For a plugin from a [marketplace hosted on claude.ai](/docs/en/plugins/install#add-from-claude-ai), the version claude.ai records for the plugin is its version, and the manifest's `version` isn't read.

### How Claude Code computes the version

For a marketplace you added by source, Claude Code picks the rule by the `source` type of the plugin's marketplace entry. The [marketplace reference](/docs/en/plugins/marketplace-reference#plugin-sources) lists the source types. For every source type in that list except `command`:

1. The `version` field in the plugin's manifest comes first
2. Then the `version` field in the plugin's marketplace entry
3. When neither is set, the version comes from the source type:

| Source type | Version when no `version` field is set |
| :- | :- |
| `github`, `url`, or `git-subdir` | The commit SHA of the source, shortened to 12 characters. A `git-subdir` version also carries a hash of the subdirectory path |
| `archive` | The SHA-256 digest, shortened to 12 characters: the `sha256` pin in the marketplace entry, or the digest of the downloaded file when there is no pin |
| Relative path inside a Git-hosted marketplace | The commit SHA of the installed directory |
| Local directory, when neither the plugin directory nor its marketplace is a git repository | `unknown` |
| `npm` | `unknown` |

Claude Code doesn't take the version from a repository that encloses the install path, such as a git-managed `~/.claude`.

For a `command` source, Claude Code always derives the version from what the command produced: a 12-character hash on its own, or `<manifest version>-<hash>` when the manifest sets one. The marketplace entry's `version` is ignored for command sources. For what the hash covers, see [Copy mode and link mode](/docs/en/plugins/marketplace-reference#copy-mode-and-link-mode).

Because the manifest comes first, a manifest that pins `"version": "1.0.0"` keeps every user on the cached copy until its author changes the string, however many commits they push. To let users track commits instead, leave `version` out of both the manifest and the entry. [Host a marketplace](/docs/en/plugins/host-marketplace) covers which choice fits which release setup.

### When Claude Code refreshes a marketplace before an install

When you install a plugin, Claude Code looks it up in its local copy of the marketplace catalog. You can run `/plugin install` in a session or `claude plugin install` in your shell, and name the plugin with or without its marketplace. The table shows which of those combinations refresh the local copy.

| Plugin name | Command | What Claude Code refreshes |
| :- | :- | :- |
| `name@marketplace` | `/plugin install` or `claude plugin install` | The named marketplace, before the lookup |
| `name` alone | `/plugin install` | Only marketplaces that have auto-update on, and only after the lookup misses |
| `name` alone | `claude plugin install` | Nothing. It reads the cached catalogs without refreshing |

The refresh before a `name@marketplace` install doesn't depend on the marketplace's auto-update setting or on `DISABLE_AUTOUPDATER`.

When the refresh fails, the install proceeds from the cached catalog and `claude plugin install` reports `marketplace not refreshed`.

Claude Code skips the refresh before a `name@marketplace` install when:

* The marketplace was added from a local `file` or `directory` source, or is defined inline in settings with a [`settings` source](/docs/en/settings-reference#extraknownmarketplaces)
* A [seed directory](/docs/en/env-vars) supplies the marketplace
* Claude Code refreshed the marketplace within the last 30 seconds
* You set `CLAUDE_CODE_DISABLE_NONESSENTIAL_TRAFFIC`
* [Managed settings](/docs/en/plugins/org#restrict-what-users-can-install) block the marketplace, in which case Claude Code also refuses the install

### When auto-update runs

In an interactive session, after you send your first message, Claude Code waits a random delay of up to ten minutes. It then refreshes every marketplace with auto-update on and updates the plugins installed from them on disk.

To load the new versions in a running session, run [`/reload-plugins`](/docs/en/plugins/cli-reference#reload-plugins). Otherwise, they load by the next time you start Claude Code.

#### Which marketplaces and plugins auto-update

To decide whether a marketplace auto-updates, Claude Code uses the first of these that applies:

1. **`autoUpdate` on its `extraKnownMarketplaces` entry** in a settings file
2. **`autoUpdate` on its `known_marketplaces.json` entry**, which the auto-update toggle under `/plugin` **Marketplaces** writes. When your user, project, or local settings also declare the marketplace under `extraKnownMarketplaces`, the toggle writes `autoUpdate` there as well
3. **The default**: on for Anthropic's official marketplaces such as `claude-plugins-official`, off for `knowledge-work-plugins` and `first-party-plugins`, on for [marketplaces added from claude.ai](/docs/en/plugins/install#add-from-claude-ai), and off for most other marketplaces

If you set the [environment variable](/docs/en/env-vars) `DISABLE_UPDATES=1`, `DISABLE_AUTOUPDATER=1`, or `CLAUDE_CODE_DISABLE_NONESSENTIAL_TRAFFIC=1`, auto-update is off for every marketplace and the auto-update toggle is hidden, unless you also set `FORCE_AUTOUPDATE_PLUGINS=1`.

Auto-update also skips a plugin whose marketplace entry declares a `headersHelper` command. See [when the `/plugin` **Errors** tab lists such a plugin](/docs/en/plugins/host-marketplace#installs-and-updates-that-refuse-the-command-instead-of-asking).

> [!NOTE]
>
> If a plugin you installed from a marketplace stays at an old version in the desktop app, see [A plugin doesn't update in the desktop app](/docs/en/plugins/troubleshooting#a-plugin-doesnt-update-in-the-desktop-app).

#### Updates during a running session

When a copied plugin updates mid-session, hook commands, monitors, MCP servers, and LSP servers keep using the previous version's path. Run `/reload-plugins` to switch hooks, MCP servers, and LSP servers to the new path. Monitors require a session restart.

### When a command source re-runs

Plugins with a `command` source don't wait for the [auto-update pass](#when-auto-update-runs). The printed directory reflects the tool's state at the time the command ran, so Claude Code runs the [command](/docs/en/plugins/host-marketplace#change-the-command-of-a-command-source) again at these times:

* Every time you install or update the plugin
* Once per session for each enabled command-sourced plugin, in the background, shortly after the session starts. This run doesn't depend on the marketplace's auto-update setting or on `DISABLE_AUTOUPDATER`
* At startup or on `/reload-plugins`, when an enabled plugin's installed version is missing from the plugin cache

Claude Code skips the two background runs when you set [`CLAUDE_CODE_DISABLE_NONESSENTIAL_TRAFFIC`](/docs/en/env-vars). Explicit installs and updates still run the command with that variable set.

When the command's hashed output has changed, Claude Code installs the result as a new version and [reloads it](/docs/en/plugins/cli-reference#reload-plugins) in the running interactive session. If reloading would [invalidate the session's prompt cache](/docs/en/prompt-caching#enabling-or-disabling-a-plugin), your session keeps the old version until you run `/reload-plugins --force`.

## Name conflicts

When enabled plugins from different origins share a manifest name, this order decides which one loads in a terminal session, from highest precedence to lowest:

1. A plugin whose id appears in managed settings `enabledPlugins`, as `true` or `false`. A `--plugin-dir` copy whose manifest name matches the id's name part isn't loaded, and you see `--plugin-dir copy of "<name>" ignored: plugin is locked by managed settings`
2. An enabled `--plugin-dir`, `--plugin-url`, or `CLAUDE_CODE_PLUGIN_DIRS` plugin. It replaces a same-named installed marketplace plugin or skills-directory plugin:
   * **An installed marketplace plugin**: replaced silently. `claude plugin list` still shows the marketplace row as enabled, because that row reflects your settings. Only the log Claude Code writes under `~/.claude/debug/` when you start with `--debug` records `Plugin "<name>" from --plugin-dir overrides installed version`
   * **A skills-directory plugin**: replaced with a `/plugin` **Errors** tab row that reads `Not loaded — the name "<name>" is already taken by a session-only plugin (--plugin-dir / --plugin-url), which takes precedence`
3. An installed marketplace plugin. A skills-directory plugin of the same name gets the same `Not loaded` row, naming the installed plugin
4. A skills-directory plugin. Between two of these, the copy under `~/.claude/skills/` loads and the project's `.claude/skills/` copy isn't loaded, with a row that says which path shadowed it
5. A plugin [synced from claude.ai](#synced-plugins). In a terminal session, when an enabled plugin from another origin has the same name, Claude Code loads that plugin and reports the synced copy as not loaded. To use the claude.ai copy instead, disable your own copy

Because the order compares manifest names, a `--plugin-dir` plugin named `hello-plugin` replaces `hello@example-marketplace` when that plugin's manifest also says `"name": "hello-plugin"`.

In the Desktop app, a plugin your organization requires loads ahead of a `--plugin-dir` or skills-directory plugin with the same name.

### Hooks when two enabled plugins share a name

When you install and enable two plugins with the same manifest name from different marketplaces, both appear as enabled in `/plugin`, but the hooks of one of them are left out. One plugin per name registers the hooks in its `hooks/hooks.json`, and one plugin per name loads a [hooks module](/docs/en/plugins/mods/overview). When your organization's managed settings turn on one of the copies, that copy holds the name. Otherwise the copy Claude Code loads first holds it.

To see which copy holds the name, run `/plugin` in your session and open the **Errors** tab. A note there for the copy whose hooks were left out names the copy that holds the name, and the left-out copy's details show the same note. For `hooks/hooks.json` hooks the note begins `Its hooks.json hooks do not run`, and for a hooks module it begins `Its hooks module does not load`. The note requires Claude Code v2.1.296 or later.

To run the left-out copy's hooks instead, disable or uninstall the copy that holds the name, then run `/reload-plugins` in your session. The reload registers the remaining copy's hooks and clears the note. When the copy that holds the name is one your managed settings turn on, you can't disable it, and the other copy's hooks stay off while both are installed.

### Keep a session-only plugin from loading

To keep a `--plugin-dir` plugin from shadowing anything, or to turn one off when a parent process passes the flag for you, set its id to `false` in any settings file. For a plugin whose manifest name is `hello-plugin`, the entry is `"enabledPlugins": {"hello-plugin@inline": false}`. A disabled session-only plugin doesn't shadow, so the marketplace or skills-directory copy loads instead.

## Next steps

* [Install and manage plugins](/docs/en/plugins/install): the install, enable, disable, and update steps themselves
* [Troubleshoot plugins](/docs/en/plugins/troubleshooting): error messages by the stage that produces them
* [Plugin commands reference](/docs/en/plugins/cli-reference): the flags and commands named on this page
* [Manage plugins for your organization](/docs/en/plugins/org): the managed settings that force-enable or block plugins