# Plugin manifest reference
Source: https://code.claude.com/docs/en/plugins/manifest-reference

Reference for plugin.json: fields with types and defaults, accepted path forms, and the userConfig and environment variable schemas.

A plugin manifest is the `plugin.json` file in a plugin's `.claude-plugin/` directory. It carries the plugin's metadata and the [`userConfig`](#user-configuration) values that Claude Code prompts the user for. It also declares any component that you define inline or keep outside its [default location](#standard-layout).

This reference is for plugin creators, and for marketplace owners who put component fields in a marketplace entry.

> [!NOTE]
>
> These cases are covered on other pages:
>
> * **Learning to build a plugin**: start with [Create a plugin](/docs/en/plugins/create)
> * **What each component does at runtime**: see [Plugin components](/docs/en/plugins/components)

Start at the section that matches what you're looking up:

* A field: the [Fields table](#fields) gives each field's type, whether it's required, its default, and what it accepts. [Path rules](#path-rules) covers the `./` prefix and containment for every component path
* A `userConfig` option or a `channels` entry: the [User configuration](#user-configuration) and [Channels](#channels) schemas
* `${CLAUDE_PLUGIN_ROOT}` or another variable a plugin can reference: [Environment variables](#environment-variables)
* Where each component's files go: [Standard layout](#standard-layout)
* A message from the `claude plugin validate` command: [Troubleshoot plugins](/docs/en/plugins/troubleshooting#claude-plugin-validate-reports-errors)

## Manifest file

The manifest is optional. Without it, Claude Code loads the components it finds in the [standard layout](#standard-layout). The plugin name then comes from the marketplace entry, or from the directory name when you load the plugin with `--plugin-dir`.

Write a manifest when you want metadata, a component outside its default directory, `userConfig`, or an inline component definition.

Save the manifest at `.claude-plugin/plugin.json` under the plugin root. Put every other plugin file at the plugin root, not inside `.claude-plugin/`. That includes `skills/`, `commands/`, and `hooks/`.

The following example sets most of the keys in the [Fields table](#fields). It passes validation in a plugin directory that contains each referenced path.

```json theme={null}
{
  "name": "deploy-tools",
  "displayName": "Deploy Tools",
  "version": "1.2.0",
  "description": "Deployment commands, a review agent, and a status monitor",
  "author": {
    "name": "Example Team",
    "email": "dev@example.com",
    "url": "https://example.com"
  },
  "homepage": "https://example.com/docs/deploy-tools",
  "repository": "https://github.com/example/deploy-tools",
  "license": "MIT",
  "keywords": ["deployment", "ci"],
  "defaultEnabled": true,
  "dependencies": ["secrets-vault"],
  "metadata": { "catalogId": "cat-123" },
  "skills": ["./extra-skills/"],
  "commands": {
    "status": {
      "source": "./commands/status.md",
      "description": "Show the current deployment status"
    },
    "about": {
      "content": "Explain what the deploy-tools plugin provides.",
      "description": "Describe this plugin"
    }
  },
  "agents": ["./agents/reviewer.md"],
  "hooks": "./config/extra-hooks.json",
  "mcpServers": {
    "deploy-api": {
      "command": "node",
      "args": ["${CLAUDE_PLUGIN_ROOT}/server.js"]
    }
  },
  "lspServers": "./.lsp.json",
  "outputStyles": "./styles/",
  "experimental": {
    "themes": "./themes/",
    "monitors": "./config/monitors.json"
  },
  "userConfig": {
    "api_token": {
      "type": "string",
      "title": "API token",
      "description": "Token for the deployment API",
      "sensitive": true
    }
  }
}
```

### Unrecognized fields

An unrecognized top-level key is stripped, and an unrecognized key inside a `userConfig` option, `channels` entry, `lspServers` config, or `monitors` entry is rejected:

* **Top-level fields**: the field is stripped and the plugin loads. `claude plugin validate` reports each unrecognized top-level field as a warning
* **Strict objects**: `userConfig` options, `channels` entries, `lspServers` configs, and `monitors` entries are strict. An unknown key inside one is an error, and the plugin doesn't load

### Validate the manifest

`claude plugin validate` is the authoritative check for a manifest. Run it from your shell against the plugin directory:

```bash theme={null}
claude plugin validate ./my-plugin
```

The command reports one of these results:

* **`Validation passed`**: the manifest loads
* **`Validation passed with warnings`**: the manifest loads, but the validator found something to fix, such as an unknown top-level field that Claude Code strips, a `name` that isn't kebab-case, or a missing `version`, `description`, or `author`. Pass `--strict` to turn warnings into failures in CI
* **`Validation failed`**: the manifest has a type mismatch, a path that is missing or escapes the plugin root, or an unknown key inside a `userConfig` option, `channels` entry, `lspServers` config, or `monitors` entry. Claude Code reports the same problem when it loads the plugin

The command also checks each MCP server entry the plugin declares in `.mcp.json`, in a `.json` file that [`mcpServers`](#mcpservers) names, or inline in `plugin.json`. These MCP checks require Claude Code v2.1.281 or later and include:

* **Errors**: an entry Claude Code would drop when it loads the plugin, a `${user_config.KEY}` reference to an option the manifest doesn't declare, and a remote `url` that isn't a valid absolute URL
* **Warnings**: an `http://` or `ws://` URL to a non-loopback host, and a header value that looks like a literal credential

## Fields

The table lists top-level keys in `plugin.json`. `name` is the only required key. Where a field name is a link, the linked section has its full rules.

For component keys such as `commands` and `hooks`, [Component path forms](#component-path-forms) shows each accepted shape with an example, and every path follows the [path rules](#path-rules) for the `./` prefix, extensions, and containment.

| Field | Type | Description |
| :- | :- | :- |
| `$schema` | String | JSON Schema URL for editor autocomplete. Claude Code ignores it at load time |
| [`name`](#name) | String | Plugin identifier, required. Use kebab-case. Every component is namespaced under it |
| [`displayName`](#displayname) | String | Name shown in UI in place of `name` |
| [`version`](#version) | String | Version string. Setting it keeps users on that version until you change it |
| `description` | String | Short explanation of what the plugin provides |
| `author` | Object | `name`, which is required, plus optional `email` and `url` |
| `homepage` | String | Documentation URL. Must parse as a URL |
| `repository` | String | Source repository URL. Not validated |
| `license` | String | SPDX identifier such as `MIT` or `Apache-2.0` |
| `keywords` | Array of strings | Discovery tags |
| [`metadata`](#metadata) | Object | Free-form object for your own data. Claude Code doesn't read it |
| [`icon`](#directory-listing-fields) | String | Icon for the plugin's listing in Anthropic's directory |
| [`documentationUrl`](#directory-listing-fields) | String | Documentation link for the plugin's listing in Anthropic's directory |
| [`supportUrl`](#directory-listing-fields) | String | Support link for the plugin's listing in Anthropic's directory |
| [`privacyPolicyUrl`](#directory-listing-fields) | String | Privacy policy link for the plugin's listing in Anthropic's directory |
| [`termsOfServiceUrl`](#directory-listing-fields) | String | Terms of service link for the plugin's listing in Anthropic's directory |
| [`defaultEnabled`](#defaultenabled) | Boolean | Whether the plugin starts enabled when the user hasn't set it. Defaults to `true` |
| `engines` | Object | The Claude Code versions that the plugin works on, as a [semver range](https://github.com/npm/node-semver#ranges) under the `claude-code` key, such as `"engines": { "claude-code": ">=2.1.400" }`. Requires Claude Code v2.1.323 or later. To keep the plugin working on v2.0.15 through v2.1.75, omit `engines`. Those versions reject the manifest with an `Unrecognized key` error when it has the field |
| [`dependencies`](#dependencies) | Array of strings or objects | Plugins that must be enabled for this one to work |
| `network` | Object | The hosts your plugin reaches, such as `"network": { "hosts": ["api.example.com"] }`, in [`sandbox.network.allowedDomains`](/docs/en/settings-reference#sandbox-network-alloweddomains) syntax. `claude plugin validate` lists them. The field doesn't allow or block any host. Requires Claude Code v2.1.328 or later |
| [`userConfig`](#user-configuration) | Object | Values Claude Code prompts the user for when the plugin is enabled |
| `types` | Path | A `.d.ts` file that declares the `$.state` values and `$` nouns of a [mod](/docs/en/plugins/mods/reference#files) |
| [`channels`](#channels) | Array of objects | Message channels the plugin provides, each bound to one of its MCP servers |
| `skills` | Path, or array of paths | Directories to scan for skills, each a directory of `<name>/SKILL.md` folders or one folder holding `SKILL.md` directly. `"."` names the plugin root. Adds to the default `skills/` scan |
| [`commands`](#commands) | Path, array of paths, or object | Flat `.md` command files, directories of them, or an object map of command name to `source` or `content`. Replaces the default `commands/` scan |
| `agents` | Path, or array of paths | Agent `.md` files. Directories aren't accepted. Replaces the default `agents/` scan |
| [`hooks`](#hooks) | Path, object, or array of either | `.json` hook files or inline hook config. Loaded together with `hooks/hooks.json` |
| [`mcpServers`](#mcpservers) | Path, object, or array of either | `.json` MCP config files, `.mcpb` or `.dxt` bundles, or inline server configs keyed by name. Loaded together with `.mcp.json`; a server name declared later replaces an earlier one |
| [`lspServers`](#lspservers) | Path, object, or array of either | `.json` LSP config files or inline server configs keyed by name. Loaded together with `.lsp.json` |
| `outputStyles` | Path, or array of paths | Output style files or directories. Replaces the default `output-styles/` scan |
| `workflows` | Path, or array of paths | [Workflow](/docs/en/workflows#distribute-a-workflow-in-a-plugin) `.js` files or directories. Replaces the default `workflows/` scan |
| `experimental` | Object | Container for `themes`, `monitors`, and `evals`, whose manifest shape may still change |
| `experimental.themes` | Path, or array of paths | Theme files or directories. Replaces the default `themes/` scan. A top-level `themes` key still loads, with a `claude plugin validate` warning |
| [`experimental.monitors`](#monitors) | Path, or inline array | A `.json` file holding the monitors array, or the array itself. Defaults to `monitors/monitors.json`. A top-level `monitors` key still loads, with a `claude plugin validate` warning. Monitors [don't start with the `-p` flag](/docs/en/plugins/components#monitors) |
| `experimental.evals` | Path, or array of paths | Directory that holds the plugin's [eval cases](/docs/en/plugin-evals#use-a-different-eval-directory) when it isn't the default `evals/`. `claude plugin eval --eval-dir` overrides it |

In the Type column, a path is a string relative to the plugin root, such as `"./custom/commands"`.

### `name`

The plugin identifier. It must be non-empty, with no spaces, `@`, `:`, path separators, control characters, or bidirectional-formatting characters; use kebab-case.

Claude Code namespaces every component under it, so an agent `reviewer` in plugin `deploy-tools` appears as `deploy-tools:reviewer`.

`claude plugin validate` also checks that the name doesn't pass as one of Anthropic's own plugins. The check ignores case and treats any run of separators as one:

| Name | Result |
| :- | :- |
| Starts with `claude-`, `anthropic-`, `anthropics-`, or `cc-plugin-` | Error |
| Is `claude`, `anthropic`, `anthropics`, `claude-code`, or `claude-mods` | Error |
| Puts `official` beside `claude` or `anthropic`, such as `official-claude-tools` | Error |
| Has `claude`, `anthropic`, or `anthropics` as a whole word anywhere else, such as `mcp-for-claude` | Warning |

The error reads `Plugin name "<name>" is reserved: it passes as one of Anthropic's own`, and the warning reads `Plugin name "<name>" reads as one of Anthropic's own`. `claude plugin init` and `claude plugin tag` refuse a name that draws the error. Claude Code still installs and loads a plugin whose name they refuse.

### `displayName`

The name shown in UI in place of `name`. It may contain spaces and any casing, and it isn't used for namespacing or lookup.

For a marketplace-installed plugin, a `displayName` on the [marketplace entry](/docs/en/plugins/marketplace-reference#plugin-entries) takes precedence over this value.

### `version`

A version string, not checked against semver. Setting it pins the plugin to that version until you change it; see [Versions and updates](/docs/en/plugins/loading#versions-and-updates). A plugin with a [`command` source](/docs/en/plugins/marketplace-reference), a plugin from a [marketplace hosted on claude.ai](/docs/en/plugins/install#add-from-claude-ai), and a plugin [loaded in place](/docs/en/plugins/loading#find-plugins-on-disk) from a marketplace added from a local path aren't pinned by this field.

### `metadata`

A free-form object for your own data, such as catalog or entitlement fields. Claude Code doesn't read it.

### Directory listing fields

Anthropic's directory reads the `icon`, `documentationUrl`, `supportUrl`, `privacyPolicyUrl`, and `termsOfServiceUrl` fields from `plugin.json` for your plugin's listing when you [submit the plugin](/docs/en/plugins/publish#submit-to-anthropics-directory). Claude Code ignores them at load time. Set them only in `plugin.json`. In a [marketplace entry](#marketplace-entries-and-the-manifest), `claude plugin validate` reports each one as an unknown field.

Set `icon` to the path of an image file inside the plugin, such as `./logo.png`, and each of the four URL fields to an `https://` URL.

> [!NOTE]
>
> `claude plugin validate` doesn't report these fields in `plugin.json` as unknown on Claude Code v2.1.281 or later. Earlier versions print an `Unknown field` warning for each one, so a `--strict` run fails on those versions.

### `defaultEnabled`

Whether the plugin starts enabled when the user hasn't set it in [`enabledPlugins`](/docs/en/settings-reference#enabledplugins). Defaults to `true`. The same field in the marketplace entry overrides this one. For a plugin synced from the user's claude.ai account, see [Control which synced plugins load](/docs/en/plugins/loading#control-which-synced-plugins-load).

When a user installs a marketplace plugin and it starts enabled, the marketplace plugins it depends on also start enabled, even when those plugins set this field to `false`.

Once a user's `enabledPlugins` entry is written, it persists across plugin updates, so changing `defaultEnabled` in a later release doesn't change the setting for an existing user.

### `dependencies`

Plugins that must be enabled for this one to work. Each entry is `"name"`, `"name@marketplace"`, or `{ "name": "...", "marketplace": "...", "version": "..." }`. Bare names resolve against this plugin's own marketplace. See [dependency constraints](/docs/en/plugins/dependencies).

## Component path forms

Every component key accepts a path relative to the plugin root. `hooks`, `mcpServers`, `lspServers`, and `experimental.monitors` also accept inline configuration, `commands` also accepts an object map, and `mcpServers` also accepts MCP bundle paths and URLs. The examples that follow show each accepted shape once. For what each component does at runtime, see [Plugin components](/docs/en/plugins/components).

### Path-only fields

`agents`, `skills`, `outputStyles`, `workflows`, and `experimental.themes` take one path or an array of paths. `agents` entries must be `.md` files, and `skills` entries must be directories. The other three accept a directory or a file.

```json theme={null}
{
  "agents": ["./custom-agents/reviewer.md", "./custom-agents/tester.md"],
  "skills": ["./extra-skills/", "."],
  "outputStyles": "./styles/"
}
```

### `commands`

`commands` takes a path, an array of paths, or an object map. A path names a flat `.md` command file or a directory. In the object map, each key becomes the command name after the plugin prefix. For example, `"about"` in plugin `deploy-tools` runs as `/deploy-tools:about`.

Each value sets exactly one of `source` or `content`, and an entry that sets both or neither fails validation. The other fields in this table are optional:

| Field | Type | Description |
| :- | :- | :- |
| `source` | string | Path to the command's Markdown file, relative to the plugin root |
| `content` | string | Inline Markdown for the command body, instead of `source` |
| `description` | string | Description shown for the command |
| `argumentHint` | string | Argument hint shown after the command name, such as `[file]` |
| `model` | string | Default model for the command |
| `allowedTools` | array of strings | Tools the command may use without prompting |

This map declares one command from a file and one from inline content:

```json theme={null}
{
  "commands": {
    "status": { "source": "./commands/status.md", "argumentHint": "[env]" },
    "about": { "content": "Explain what this plugin provides." }
  }
}
```

### `hooks`

`hooks` takes a `.json` file path, an inline hooks object in the same shape as [`hooks` in `settings.json`](/docs/en/hooks#configuration), or an array mixing both. For hook events and handler fields, see the [hooks reference](/docs/en/hooks#hook-events).

A hooks file wraps the event map in a top-level `"hooks"` key, the shape [`hooks/hooks.json`](/docs/en/plugins/components#hooks) uses. A file that contains only the event map, without that wrapper, fails to load. An inline object is the event map itself, with no wrapper.

Claude Code merges whatever you declare with `hooks/hooks.json` when that file exists. This array loads one hooks file and declares one inline `PostToolUse` hook:

```json theme={null}
{
  "hooks": [
    "./config/extra-hooks.json",
    {
      "PostToolUse": [
        {
          "matcher": "Write|Edit",
          "hooks": [
            { "type": "command", "command": "\"${CLAUDE_PLUGIN_ROOT}\"/scripts/format.sh" }
          ]
        }
      ]
    }
  ]
}
```

The file that array names carries the `"hooks"` wrapper around its own event map:

```json config/extra-hooks.json theme={null}
{
  "hooks": {
    "PreToolUse": [
      {
        "matcher": "Bash",
        "hooks": [
          { "type": "command", "command": "\"${CLAUDE_PLUGIN_ROOT}\"/scripts/check-command.sh" }
        ]
      }
    ]
  }
}
```

### `mcpServers`

`mcpServers` takes a `.json` file path, an MCP bundle path or URL, an inline map, or an array mixing them. For server config fields, see [plugin-provided MCP servers](/docs/en/mcp#plugin-provided-mcp-servers).

Claude Code loads `.mcp.json` at the plugin root first, then each declared shape in order. A server name declared later replaces an earlier one.

An `mcpServers` value takes one of these shapes:

| Shape | Example value | What Claude Code does |
| :- | :- | :- |
| `.json` file path | `"./mcp/servers.json"` | Reads the file as an `mcpServers` map |
| MCP bundle path | `"./bundle.mcpb"` | Extracts the `.mcpb` or `.dxt` bundle into `mcpb/` under the [plugins root](/docs/en/plugins/loading#find-plugins-on-disk) and reads its server config |
| MCP bundle URL | `"https://example.com/server.mcpb"` | Downloads the bundle, then extracts and reads it the same way |
| Inline map | `{ "deploy-api": { "command": "node", "args": ["${CLAUDE_PLUGIN_ROOT}/server.js"] } }` | Uses the map as server configs keyed by name |

A bundle path or URL must end in `.mcpb` or `.dxt`. Any other extension fails validation.

### `lspServers`

`lspServers` takes a `.json` file path, an inline map of server name to config, or an array of either.

Claude Code loads `.lsp.json` at the plugin root first, then each declared config in order. A server name declared later replaces an earlier one.

Each server config is a strict object with these fields. An unknown key fails validation.

| Field | Required | Description |
| :- | :- | :- |
| `command` | Yes | Language server binary. No spaces unless the value starts with `/`; put arguments in `args` |
| `extensionToLanguage` | Yes | Map of file extension to LSP language ID, at least one entry. Keys start with a dot, such as `".go"` |
| `args` | No | Arguments passed to the server |
| `transport` | No | Communication transport: `stdio` (default) or `socket`. Claude Code accepts `socket` but runs every server over stdio, so the stdout protocol rules apply to all servers |
| `env` | No | Environment variables for the server process |
| `initializationOptions` | No | Options sent in the initialize request |
| `settings` | No | Settings sent by `workspace/didChangeConfiguration` |
| `workspaceFolder` | No | Workspace folder path for the server |
| `startupTimeout` | No | Milliseconds to wait for the server to answer the initialize request, a positive integer. When set, Claude Code stops a server that exceeds it. When unset, Claude Code waits until the server answers. See [Configure a slow language server](/docs/en/plugins/components#configure-a-slow-language-server) |
| `shutdownTimeout` | No | Milliseconds to wait for a graceful shutdown, a positive integer. When the timeout elapses, Claude Code terminates the server process. Defaults to `60000` on v2.1.333 or later |
| `requestTimeout` | No | Milliseconds to wait for the server to answer a request, a positive integer. Defaults to `60000`, so a request the server never answers fails after 60 seconds. Requires v2.1.288 or later |
| `restartOnCrash` | No | Whether to restart the server after it crashes. Defaults to `true`. Set to `false` to leave a crashed server stopped instead of restarting it. Also controls whether the server restarts after a [startup timeout](/docs/en/plugins/components#configure-a-slow-language-server) |
| `maxRestarts` | No | Restart attempts before giving up, zero or more |
| `diagnostics` | No | Whether to push diagnostics into context after edits. Defaults to `true` |

This inline config runs `gopls` for `.go` files:

```json theme={null}
{
  "lspServers": {
    "go": {
      "command": "gopls",
      "args": ["serve"],
      "extensionToLanguage": { ".go": "go" }
    }
  }
}
```

For the language servers Anthropic publishes as plugins and how the servers behave at runtime, see [Code intelligence](/docs/en/plugins/code-intelligence).

### `monitors`

`experimental.monitors` takes a `.json` file path or the inline array. When you omit the key, Claude Code loads `monitors/monitors.json` if it exists.

Each entry is a strict object with these fields.

| Field | Required | Description |
| :- | :- | :- |
| `name` | Yes | Identifier unique within the plugin |
| `command` | Yes | Shell command Claude Code runs as a persistent background process in the session working directory |
| `description` | Yes | Short summary shown in the task panel and notification summaries |
| `when` | No | With `"always"`, the default, the monitor starts at session start and on plugin reload. With `"on-skill-invoke:<skill>"`, it starts the first time that skill runs |

This inline array declares one monitor that starts the first time the `deploy` skill runs:

```json theme={null}
{
  "experimental": {
    "monitors": [
      {
        "name": "deploy-status",
        "command": "\"${CLAUDE_PLUGIN_ROOT}\"/scripts/poll-deploy.sh",
        "description": "Deployment status changes",
        "when": "on-skill-invoke:deploy"
      }
    ]
  }
}
```

A monitor `command` can't reference `${user_config.*}`. See [Fields that run through a shell](#fields-that-run-through-a-shell).

## Path rules

Every component path in a manifest is relative to the plugin root and must start with `./`. A path such as `commands/foo.md` fails validation. `skills` and `mcpServers` each accept one form outside that rule:

* **`skills`**: also accepts `"."`. Both `"."` and `"./"` denote the plugin root
* **`mcpServers`**: also accepts an `https://` bundle URL

`experimental.evals` isn't a component path, so the rules in this section don't cover it, and `claude plugin eval` checks the value when it runs instead. It names a directory below the plugin root, such as `"quality/evals"`, with or without the `./` prefix. With an array, only the first entry is used. For what the value accepts and what happens with an unusable one, see [Use a different eval directory](/docs/en/plugin-evals#use-a-different-eval-directory).

### Containment and existence

Every component path must resolve inside the plugin root and must exist. `claude plugin validate` checks the paths under every component key:

* **Containment**: a path that resolves outside the plugin root doesn't load, and the `/plugin` **Errors** tab shows `<component> path escapes plugin directory: <path>`. A path containing `..` is the usual case, and `claude plugin validate` reports the error `Path contains ".." which could be a path traversal attempt`. For an `mcpServers` or `lspServers` file, a [`path not read`](/docs/en/errors#server-file-path-not-read) message means the path is absolute or contains `..`
* **Existence**: a path that doesn't exist doesn't load, and the `/plugin` **Errors** tab shows `<component> path not found: <path>`. `claude plugin validate` reports the error `Path not found`

### How each key combines with its default location

Each component key either replaces its default location, adds to it, or merges with it:

* **Replaces the default**: `commands`, `agents`, `outputStyles`, `workflows`, `experimental.themes`, `experimental.monitors`. When you set `commands`, the default `commands/` directory isn't scanned. To keep the default and add more, list it explicitly: `"commands": ["./commands/", "./extras/"]`
* **Adds to the default**: `skills`. The `skills/` directory is still scanned, and the listed directories load alongside it
* **Merges**: `hooks`, `mcpServers`, `lspServers`. The default file loads first, and what the manifest declares merges into it, as described under [Component path forms](#component-path-forms)

If a plugin has a default folder such as `commands/` and also sets the manifest key that replaces it, Claude Code loads the manifest paths and not the folder. `claude plugin list` and the `/plugin` interface then show the warning `Default <folder>/ folder is ignored because the manifest sets "<key>"`.

To avoid the warning, set the key to a path inside that folder: `"commands": ["./commands/deploy.md"]` names a file in the default folder and produces no warning.

## User configuration

`userConfig` declares values Claude Code prompts the user for when the plugin is enabled, so users don't edit `settings.json` themselves.

Keys are identifiers made of letters, digits, and underscores, and can't start with a digit.

Each value is a strict object with these fields. An unknown key fails validation.

| Field | Required | Description |
| :- | :- | :- |
| `type` | Yes | One of `string`, `number`, `boolean`, `directory`, or `file` |
| `title` | Yes | Label shown in the configuration dialog |
| `description` | Yes | Help text shown beneath the field |
| `required` | No | If `true`, the configuration dialog doesn't accept an empty value |
| `default` | No | Value used when the user provides nothing: a string, number, boolean, or array of strings |
| `options` | No | For `string`, the values the field accepts, shown as a picker in `/config`. See [Limit a field to fixed options](#limit-a-field-to-fixed-options). Requires Claude Code v2.1.271 or later |
| `multiple` | No | For `string`, allows an array of strings |
| `sensitive` | No | If `true`, masks input and stores the value in [Claude Code's credential store](/docs/en/settings-reference#pluginconfigs) instead of `settings.json` |
| `min` / `max` | No | Bounds for `number` |

Each option of each enabled plugin also appears as a row in the `/config` panel, except `sensitive` options and `multiple` lists. The `/config` rows require Claude Code v2.1.269 or later.

This `userConfig` declares an endpoint and a masked token:

```json theme={null}
{
  "userConfig": {
    "api_endpoint": {
      "type": "string",
      "title": "API endpoint",
      "description": "Your team's API endpoint"
    },
    "api_token": {
      "type": "string",
      "title": "API token",
      "description": "API authentication token",
      "sensitive": true
    }
  }
}
```

### Limit a field to fixed options

Set `options` on a `userConfig` field to make users pick its value from a fixed list.

To limit a `tone` field to three options, list them in `options` and set `default` to one of them:

```json theme={null}
{
  "userConfig": {
    "tone": {
      "type": "string",
      "title": "Tone",
      "description": "Voice for generated replies",
      "options": ["neutral", "warm", "formal"],
      "default": "neutral"
    }
  }
}
```

If you declare `options` on any field, users on Claude Code versions before v2.1.271 can't load the plugin.

`options` applies to a `string` field that isn't `multiple` or `sensitive`. Set `default` to one of the listed values, or set `required: true` so the user must pick one. Each option is a plain label of 1 to 64 characters, and `claude plugin validate`, which you run in your shell, reports anything else it rejects. A plugin whose `options` break these rules fails to load.

### Where values are stored

Non-sensitive values are saved under [`pluginConfigs`](/docs/en/settings-reference#pluginconfigs) in the user's `settings.json`. Sensitive values go to [Claude Code's credential store](/docs/en/settings-reference#pluginconfigs) instead.

### Reference a saved value

Reference a saved value where the plugin needs it, in one of two forms:

* **`${user_config.KEY}`**: substituted in MCP server config, LSP server config, [exec-form](/docs/en/hooks#exec-form-and-shell-form) hook `args`, and skill and agent content. In skill and agent content, only non-sensitive values are substituted, and a sensitive value there becomes a placeholder
* **`CLAUDE_PLUGIN_OPTION_<KEY>`**: exported to hook processes for every option, with `<KEY>` uppercased. A shell-form hook reads `$CLAUDE_PLUGIN_OPTION_API_TOKEN` for `api_token`

### Fields that run through a shell

Shell-form hook commands, monitor commands, and MCP [`headersHelper`](/docs/en/mcp#use-dynamic-headers-for-custom-authentication) reject `${user_config.*}`. A component that references it in one of these fields fails with an [error](/docs/en/errors#plugin-command-references-user-config) instead of running, because the field's value is passed to a shell that would re-parse the substituted value.

The table shows how the value can reach each of these fields instead.

| Field | How the value can reach it |
| :- | :- |
| Shell-form hook commands | Use [exec form](/docs/en/hooks#exec-form-and-shell-form) with `args`, or read `CLAUDE_PLUGIN_OPTION_<KEY>` from the hook's environment |
| Monitor commands | Not through Claude Code. Monitor processes don't receive `CLAUDE_PLUGIN_OPTION_<KEY>`, so the monitor script has to obtain the value on its own |
| MCP `headersHelper` | Not through Claude Code. The helper's environment carries `CLAUDE_PLUGIN_ROOT`, `CLAUDE_CODE_MCP_SERVER_NAME`, and `CLAUDE_CODE_MCP_SERVER_URL` but no option values, so the helper script has to obtain the value on its own |

## Channels

`channels` declares the message channels a plugin provides, such as a bridge to a chat app. When you declare one, Claude Code can prompt for the channel's configuration when the plugin is enabled. For how the server injects messages, see the [channels reference](/docs/en/channels-reference#package-as-a-plugin).

Each entry is a strict object bound to one of the plugin's MCP servers, with these fields:

| Field | Required | Description |
| :- | :- | :- |
| `server` | Yes | Key of the MCP server in this plugin's `mcpServers` that the channel binds to |
| `displayName` | No | Name shown in the configuration dialog title. Defaults to the server name |
| `userConfig` | No | Options to prompt for, in the same shape as [top-level `userConfig`](#user-configuration). Saved values substitute into `${user_config.KEY}` references in the server's `env` |

This manifest binds a channel to the plugin's `telegram` MCP server and prompts for a bot token that substitutes into the server's `env`:

```json theme={null}
{
  "mcpServers": {
    "telegram": {
      "command": "node",
      "args": ["${CLAUDE_PLUGIN_ROOT}/server.js"],
      "env": { "BOT_TOKEN": "${user_config.bot_token}" }
    }
  },
  "channels": [
    {
      "server": "telegram",
      "displayName": "Telegram",
      "userConfig": {
        "bot_token": {
          "type": "string",
          "title": "Bot token",
          "description": "Telegram bot token",
          "sensitive": true
        }
      }
    }
  ]
}
```

## Environment variables

To refer to a plugin's files, its data, or the project, use these path variables in the [fields that resolve them](#where-each-variable-resolves):

| Variable | Resolves to | Use it for |
| :- | :- | :- |
| `${CLAUDE_PLUGIN_ROOT}` | Absolute path of the plugin's installed version | Scripts, binaries, and config files bundled with the plugin |
| `${CLAUDE_PLUGIN_DATA}` | `~/.claude/plugins/data/<id>/`, created on first reference and kept across plugin updates. `<id>` is the plugin identifier with every character other than a letter, digit, `_`, or `-` replaced by `-` | Installed dependencies such as `node_modules`, generated code, and caches |
| `${CLAUDE_PROJECT_DIR}` | The project root | Project-local scripts and config files |

To keep files across updates, write them to the `${CLAUDE_PLUGIN_DATA}` directory, because the `${CLAUDE_PLUGIN_ROOT}` path [changes when the plugin updates](/docs/en/plugins/loading#find-plugins-on-disk).

By default, Claude Code deletes the `${CLAUDE_PLUGIN_DATA}` directory when you uninstall the plugin's only remaining installation. For `--keep-data` and the other cases where it's kept, see [plugin uninstall](/docs/en/plugins/cli-reference#plugin-uninstall).

### Where each variable resolves

In each plugin component, `${...}` references resolve inline in specific fields, and some components also receive the variables in their process environment:

| Plugin component | Fields where `${...}` resolves | Exported to the process |
| :- | :- | :- |
| Hook commands | Anywhere in `command` and `args` | `CLAUDE_PLUGIN_ROOT`, `CLAUDE_PLUGIN_DATA`, `CLAUDE_PROJECT_DIR`, and `CLAUDE_PLUGIN_OPTION_<KEY>` |
| Monitor commands | Anywhere in `command` | Not exported |
| MCP `stdio` servers | `command`, `args`, `env` | `CLAUDE_PLUGIN_ROOT`, `CLAUDE_PLUGIN_DATA`, `CLAUDE_PROJECT_DIR` |
| MCP `http`, `sse`, `ws` servers | `url`, `headers`, `headersHelper` | Not applicable |
| LSP servers | `command`, `args`, `env`, `workspaceFolder` | `CLAUDE_PLUGIN_ROOT`, `CLAUDE_PLUGIN_DATA`, `CLAUDE_PROJECT_DIR` |
| Skill, command, and agent content | Anywhere in the Markdown body | Not applicable |

The variables aren't present in the environment of commands Claude runs through the Bash tool, in the main session or in a subagent. In skill, command, and agent content, write the `${...}` reference in the Markdown body instead, and Claude Code substitutes the path inline when it loads the content.

### Quoting and path separators

Keep each substituted path a single argument:

* **Hook commands**: use [exec form](/docs/en/hooks#exec-form-and-shell-form) with `args` so each path is one argument with no quoting
* **Shell-form hooks and monitor commands**: wrap the variable in double quotes so a path with spaces stays one word

If you leave one of these variables outside quotes in a shell-form command in a hooks file, `claude plugin validate` warns about it unless the hook sets [`shell`](/docs/en/hooks#command-hook-fields) to `"powershell"`.

This shell-form hook runs a script bundled with the plugin:

```json theme={null}
{
  "hooks": {
    "PostToolUse": [
      {
        "hooks": [
          {
            "type": "command",
            "command": "\"${CLAUDE_PLUGIN_ROOT}\"/scripts/process.sh"
          }
        ]
      }
    ]
  }
}
```

On Windows, most substituted paths use forward slashes, as in `C:/Users/you/...`. They keep their native backslashes in an [exec-form hook](/docs/en/hooks#exec-form-and-shell-form) and in a hook that runs through PowerShell, which is the default shell on Windows when Git Bash isn't installed.

## Standard layout

Each component type has a default location under the plugin root, used when the manifest doesn't point elsewhere.

| Component | Default location | Contents |
| :- | :- | :- |
| Manifest | `.claude-plugin/plugin.json` | Plugin metadata and configuration. Optional |
| Skills | `skills/` | One `<name>/SKILL.md` per skill. A plugin with `SKILL.md` at its root, no `skills/`, and no `skills` key loads as a single skill |
| Commands | `commands/` | Flat Markdown command files. Prefer `skills/` for new plugins |
| Agents | `agents/` | Agent Markdown files. Subfolders are part of the [agent name](/docs/en/plugins/components#agents) |
| Hooks | `hooks/hooks.json` | Hook configuration |
| MCP servers | `.mcp.json` | MCP server definitions |
| LSP servers | `.lsp.json` | LSP server configurations |
| Output styles | `output-styles/` | Output style Markdown files |
| Workflows | `workflows/` | Workflow `.js` files |
| Themes | `themes/` | Theme JSON files |
| Monitors | `monitors/monitors.json` | The monitors array |
| Executables | `bin/` | Files here are on the Bash tool's `PATH` while the plugin is enabled, so Claude runs them as bare commands. claude.ai and Cowork don't install a plugin that has this directory, including one you [distribute through claude.ai organization settings](https://claude.com/docs/plugins/org-sync#keep-executables-out-of-the-top-level-bin-directory) |

A plugin that uses default locations, plus a `scripts/` folder that its hooks call, is laid out like this:

```text theme={null}
deploy-tools/
├── .claude-plugin/
│   └── plugin.json
├── skills/
│   └── deploy/
│       └── SKILL.md
├── commands/
│   └── status.md
├── agents/
│   └── reviewer.md
├── hooks/
│   └── hooks.json
├── monitors/
│   └── monitors.json
├── output-styles/
│   └── terse.md
├── themes/
│   └── dracula.json
├── workflows/
│   └── release-audit.js
├── bin/
│   └── deploy-tool
├── scripts/
│   └── format.sh
├── .mcp.json
└── .lsp.json
```

To click through this layout and read what each file does, open the [plugin explorer](/docs/en/plugins/components#explore-the-plugin-directory).

A `CLAUDE.md` at the plugin root isn't loaded as context, and `claude plugin validate` warns when it finds one. To include instructions that load into Claude's context, put them in a skill.

## Marketplace entries and the manifest

A [marketplace entry](/docs/en/plugins/marketplace-reference) accepts [its own fields](/docs/en/plugins/marketplace-reference#plugin-entries), including `strict`, and every field on this page except the [directory listing fields](#directory-listing-fields).

The `strict` field decides whether the entry may add components to a plugin that has its own `plugin.json`. It defaults to `true`.

### How entry fields combine with `plugin.json`

The entry either serves as the manifest, adds components to it, or conflicts with it:

* **No `plugin.json`**: the entry is the manifest, regardless of the `strict` field. Write the entry's `hooks` field as an inline object. If you write a file path or array instead, the `/plugin` **Errors** tab shows an error such as `not yet supported in a marketplace entry`
* **`plugin.json` present, `strict` unset or `true`**: Claude Code loads the manifest and appends the entry's `commands`, `agents`, `skills`, `outputStyles`, and `themes` to it. For `hooks`, the entry's matchers for an event replace the manifest's matchers for that same event, and events only the manifest declares keep theirs
* **`plugin.json` present, `strict: false`**: an entry that declares any of `commands`, `agents`, `skills`, `hooks`, `outputStyles`, or `themes` is a conflict, and the plugin fails to load with `Plugin <name> has conflicting manifests`

When a [marketplace entry whose `source` is the marketplace root](/docs/en/plugins/marketplace-reference) lists specific `skills` subdirectories, only those subdirectories load, and the plugin's default `skills/` directory isn't scanned. A `skills` key in the manifest instead [adds to the default](#how-each-key-combines-with-its-default-location).

### Metadata precedence

Some metadata fields have a fixed precedence regardless of `strict`:

* **`defaultEnabled` and display fields**: the entry's `defaultEnabled` and its [display fields](/docs/en/plugins/marketplace-reference#entry-and-plugin-json) such as `displayName` override the manifest's
* **`version`**: the manifest's `version` overrides the entry's
* **`name`**: when the entry lists the plugin under a different `name` than the manifest, `enabledPlugins` uses the entry name, and components are namespaced under the manifest name

For the full precedence table, see [Strict mode](/docs/en/plugins/marketplace-reference).

## Next steps

* [Add components to a plugin](/docs/en/plugins/components): what each component does at runtime, with an example that validates
* [Marketplace reference](/docs/en/plugins/marketplace-reference): the entry fields a marketplace can set for your plugin
* [Plugin commands reference](/docs/en/plugins/cli-reference#plugin-validate): `claude plugin validate` flags and output
* [Troubleshoot plugins](/docs/en/plugins/troubleshooting#claude-plugin-validate-reports-errors): validation messages with their fixes