# Marketplace reference
Source: https://code.claude.com/docs/en/plugins/marketplace-reference

Reference for marketplace.json fields, plugin entries, and the plugin and marketplace source objects, with where each is valid.

`marketplace.json` is the file that defines a plugin marketplace. It contains the marketplace's name, its owner, and one entry per plugin. Each entry's plugin source says where Claude Code fetches that plugin from.

A marketplace source is a separate object that says where Claude Code fetches the marketplace file itself. You write one in settings, or Claude Code builds one when you run `claude plugin marketplace add`.

This reference is for marketplace maintainers who need an exact field name or value, and for administrators who need to know which `source` values are valid in [`extraKnownMarketplaces`](/docs/en/settings-reference#extraknownmarketplaces), [`strictKnownMarketplaces`](/docs/en/settings-reference#strictknownmarketplaces), and [`blockedMarketplaces`](/docs/en/plugins/org#restrict-what-users-can-install).

> [!NOTE]
>
> These cases are covered on other pages:
>
> * **Building or hosting a marketplace**: see [Create a marketplace](/docs/en/plugins/create-marketplace) and [Host and maintain a marketplace](/docs/en/plugins/host-marketplace)
> * **Allowlist and blocklist recipes**: see [Manage plugins for your organization](/docs/en/plugins/org)

You can look up the marketplace file, sources, and validation output in these sections:

* **The marketplace file**: [Top-level fields](#top-level-fields) and [Plugin entries](#plugin-entries)
* **An entry's `source`**: [Plugin sources](#plugin-sources)
* **A `source` object in settings**: [Marketplace sources](#marketplace-sources)
* **Output from [`claude plugin validate <path>`](/docs/en/plugins/cli-reference)**: [Validation messages](#validation-messages)

## Marketplace file

Save the marketplace file at `.claude-plugin/marketplace.json` in your marketplace's directory.

The directory that contains `.claude-plugin/` is called the marketplace root, and every relative plugin source resolves from it, not from `.claude-plugin/`.

Each user registers one marketplace per `name`, so a user can't have two marketplaces with the same name registered at once.

Claude Code ignores an unknown top-level key or plugin-entry key rather than rejecting it, so a typo loads silently. `claude plugin validate` reports each unknown key as a warning.

### Reserved names

You can't give your marketplace any of the following names:

* **Official marketplace names**: `claude-code-marketplace`, `claude-code-plugins`, `claude-plugins-official`, `anthropic-marketplace`, `anthropic-plugins`, `agent-skills`, `anthropic-agent-skills`, `life-sciences`, `knowledge-work-plugins`, `claude-for-legal`, `claude-for-financial-services`, `financial-services-plugins`, `first-party-plugins`, and `claude-tag-plugins`. Reserved unless the marketplace comes from a `github` or `git` [marketplace source](#marketplace-sources) under `github.com/anthropics/`.
* **Community marketplace names**: `claude-community`, `claude-plugins-community`, and `healthcare`. Reserved under the same rule as the official names.
* **Plugin directory names**: `anthropic-plugin-directory` and `claude-plugin-directory`. Reserved under the same rule as the official names.
* **Names that impersonate an official marketplace**: names such as `official-claude-plugins` or `claude-plugins-v2`, and any name containing a non-ASCII character. The error is `Marketplace name impersonates an official Anthropic/Claude marketplace`. A control or bidirectional-formatting character in a name also reports `Marketplace name cannot contain control or bidirectional-formatting characters`. A marketplace already registered under such a name stops loading, along with its plugins.
* **Another spelling of a reserved name**: a name that differs from a reserved name only by a trailing dot, or by a symbol other than an underscore in place of a hyphen, so `claude.code.plugins` counts as `claude-code-plugins`. Adding the marketplace fails with [`is another spelling of "<reserved>", a reserved marketplace name`](/docs/en/errors#marketplace-name-is-another-spelling-of-a-reserved-name), and a marketplace already registered under one stops loading. This check requires Claude Code v2.1.280 or later.
* **Names Claude Code uses for plugins that don't come from a marketplace**: `inline` for plugins loaded with [`--plugin-dir`](/docs/en/plugins/cli-reference#flags-that-load-a-plugin-for-one-session), `builtin` for built-in plugins, `skills-dir` for plugins auto-loaded from [`.claude/skills/`](/docs/en/skills), and `synced` for plugins synced from your claude.ai account. `claude-plugin-test` is also reserved. `skills-dir` also appears as `{"source": "skills-dir"}` in `strictKnownMarketplaces` and `blockedMarketplaces`, described under [Source values valid only in policy lists](#source-values-valid-only-in-policy-lists).
* **Member names that every JavaScript object has**: `constructor`, `hasOwnProperty`, `isPrototypeOf`, `propertyIsEnumerable`, `toLocaleString`, `toString`, and `valueOf`. `claude plugin marketplace add` refuses a marketplace that uses one with [`Claude Code reserves this name and cannot register a marketplace under it`](/docs/en/plugins/troubleshooting#claude-code-reserves-this-name). This check requires Claude Code v2.1.296 or later.
* **Names starting with `claudeai-`**: reserved for marketplaces hosted on claude.ai. `claude plugin marketplace add` refuses any other marketplace that uses one with `Cannot add marketplace "<name>": names starting with "claudeai-" are reserved for marketplaces hosted on claude.ai`.
* **The download folder of a registered GitHub marketplace, `<owner>-<repo>`**: Claude Code downloads a marketplace added from a `github` source such as `acme/x-tools` through a folder named `acme-x-tools`, whatever that marketplace's own `name` is. While that marketplace is registered under a name other than `acme-x-tools`, `claude plugin marketplace add` refuses a different marketplace named `acme-x-tools` after downloading it, and reports `Can't use the marketplace name "acme-x-tools"`. This check requires Claude Code v2.1.290 or later.

When a registered marketplace stops loading because its name imitates an official one, `claude plugin list` and `/plugin` report `Claude Code refuses the marketplace name "<name>"`. The message tells you to remove the marketplace. Removing it also uninstalls its plugins and deletes their data, options, and secrets [where it can](/docs/en/plugins/cli-reference#plugin-marketplace-remove). This named refusal message requires Claude Code v2.1.282 or later.

If a settings file declares the marketplace inline, the message tells you to rename its entry before you remove the old name. For the steps, see [Claude Code refuses the marketplace name](/docs/en/errors#claude-code-refuses-the-marketplace-name). The message lists them in Claude Code v2.1.292 or later.

## Top-level fields

The table lists every key Claude Code reads from `marketplace.json`. `name`, `owner`, and `plugins` are required.

| Field | Type | Description |
| :- | :- | :- |
| `name` | string | Marketplace identifier: letters, digits, `.`, `_`, and `-`, starting with a letter or digit, and no `..`. `claude plugin validate` fails any other name, because Claude Code [can't install plugins from a marketplace that uses one](/docs/en/plugins/troubleshooting#cannot-install-plugins-from-a-marketplace-with-this-name). Users type the name after `@` in a [plugin id](/docs/en/plugins/loading#find-where-a-plugin-came-from) such as `my-plugin@my-marketplace` when they install a plugin. See [Reserved names](#reserved-names) |
| `owner` | object | Maintainer information. `name` is required; `email` and `url` are optional |
| `plugins` | array | [Plugin entries](#plugin-entries). Each entry is validated on its own, so one invalid entry doesn't fail the marketplace |
| `$schema` | string | JSON Schema URL for editor autocomplete. Ignored at load time |
| `description` | string | Marketplace description shown to users. `claude plugin validate` warns when it's missing |
| `version` | string | Marketplace manifest version |
| `metadata.description`, `metadata.version` | string | Alternate location for `description` and `version` |
| `metadata.pluginRoot` | string | Directory that bare plugin source names resolve under. See [Relative path plugin source](#relative-path-plugin-source) |
| `forceRemoveDeletedPlugins` | boolean | When `true`, a plugin you remove from `plugins` is uninstalled on users' machines, with exceptions. See [Host and maintain a marketplace](/docs/en/plugins/host-marketplace#rename-or-remove-a-plugin) |
| `allowCrossMarketplaceDependenciesOn` | array of strings | Marketplace names whose plugins may be installed as dependencies. See [Depend on a plugin from another marketplace](/docs/en/plugins/dependencies#depend-on-a-plugin-from-another-marketplace) |
| `renames` | object | Map from a former plugin `name` to its current name, or to `null` for a plugin you removed. See [Host and maintain a marketplace](/docs/en/plugins/host-marketplace#migrate-users-with-a-renames-map) |

## Plugin entries

Each object in the top-level `plugins` array of `marketplace.json` names a plugin and says where to fetch it. `name` and `source` are required.

Apart from the [directory listing fields](/docs/en/plugins/manifest-reference#directory-listing-fields), an entry also accepts every [`plugin.json` field](/docs/en/plugins/manifest-reference), such as `description`, `version`, `author`, `commands`, and `hooks`. For when those fields apply, see [How an entry combines with plugin.json](#entry-and-plugin-json).

The table lists the entry's own fields and the manifest fields whose meaning changes in an entry.

| Field | Type | Description |
| :- | :- | :- |
| `name` | string | Plugin identifier: letters, digits, `.`, `_`, and `-`, starting with a letter or digit. `claude plugin validate` fails other names, which Claude Code can't install. Users type it before `@` when they install, even when the plugin's own `plugin.json` sets a different `name` |
| `source` | string or object | Where to fetch the plugin. See [Plugin sources](#plugin-sources) |
| `description` | string | Shown in [`/plugin`](/docs/en/plugins/install) listings and details |
| `version` | string | Version string for the plugin. When `plugin.json` also sets `version`, `plugin.json` takes precedence and `claude plugin validate` warns. See [Plugin loading reference](/docs/en/plugins/loading) |
| `category` | string | Free-form category for organizing the catalog |
| `tags` | array of strings | Free-form tags for search |
| `strict` | boolean | Default `true`. Whether `plugin.json` is the definitive source for the plugin's components. See [Strict mode](#strict-mode) |
| `relevance` | object | Signals that tell Claude Code when to suggest the plugin. See [Recommend plugins for your org](/docs/en/plugins/relevance) |
| `dependencies` | array | Plugins that must be enabled for this one to work. Each item is `"name"`, `"name@marketplace"`, or an object. See [Plugin dependencies](/docs/en/plugins/dependencies) |
| `engines` | object | The Claude Code versions that the plugin works on, as a [semver range](https://github.com/npm/node-semver#ranges) under the `claude-code` key, such as `"engines": { "claude-code": ">=2.1.400" }`. Requires Claude Code v2.1.323 or later. To keep the marketplace working on v2.0.15 through v2.1.75, omit `engines` from every entry. Those versions reject the whole `marketplace.json` when any entry has the field |
| `defaultEnabled` | boolean | Default `true`. Whether the plugin starts enabled when the user hasn't set it in [`enabledPlugins`](/docs/en/settings-reference#enabledplugins). The entry value takes precedence over `plugin.json` |
| `displayName` | string | Human-readable name shown in the UI. When neither the entry nor the plugin's `plugin.json` sets one, users see the plugin's `name` |
| `metadata` | object | Free-form object for your own fields. Claude Code doesn't read it |
| `headers` | object | HTTP headers Claude Code sends when it downloads this entry's [archive](#archive-plugin-source). A header set here replaces a header of the same name from the marketplace source's [`headers`](#fields-by-type). Requires Claude Code v2.1.238 or later |
| `headersHelper` | string | Command that prints this entry's archive-download headers as one JSON object, for a credential that expires. The entry must also set [`"strict": false`](#strict-mode). Requires Claude Code v2.1.238 or later. See [Authenticate archive downloads](/docs/en/plugins/host-marketplace#authenticate-archive-downloads) |

### How an entry combines with plugin.json

The entry's fields apply differently to a fetched plugin that has its own `.claude-plugin/plugin.json` and to one that doesn't:

* **No `plugin.json`**: the entry is the manifest regardless of `strict`. Entry fields such as [`mcpServers`, `lspServers`, `userConfig`, and `channels`](/docs/en/plugins/manifest-reference) apply.
* **`plugin.json` present**: `plugin.json` is the manifest. [Strict mode](#strict-mode) decides whether the entry's six component fields, `commands`, `agents`, `skills`, `hooks`, `outputStyles`, and `themes`, are combined with it or rejected as a conflict. Declare `mcpServers`, `lspServers`, `userConfig`, and `channels` in `plugin.json` instead of the entry.

#### Hooks in an entry

Write the entry's `hooks` field as an inline object that maps hook event names to matcher arrays. If you write a file path or an array instead, Claude Code reports an error for the plugin, such as `not yet supported in a marketplace entry`. Put file-based hooks in the plugin's own [`hooks/hooks.json`](/docs/en/plugins/components) or `plugin.json`.

#### Display fields

Both the entry and the plugin's own `plugin.json` can set the display fields `displayName`, `description`, `author`, `homepage`, `repository`, `license`, and `keywords`. Users see these values in plugin listings and details, before and after install:

* For a field you set on the entry, users see the entry's value, even when `plugin.json` sets a different one.
* For a field the entry leaves unset, users see the `plugin.json` value.

Before install, Claude Code can read `plugin.json` only for entries with a [relative-path source](#relative-path-plugin-source), whose plugin files are inside the marketplace itself. For an entry with any other source type, users see only the entry's own fields until they install the plugin.

### Strict mode

`strict` decides what happens when the fetched plugin has its own `plugin.json` and the entry also declares any of the [component fields](#entry-and-plugin-json): `commands`, `agents`, `skills`, `hooks`, `outputStyles`, or `themes`. With `strict: true`, the default, Claude Code appends the entry's component fields to `plugin.json`, except `hooks`, whose matchers replace the manifest's per event. With `strict: false`, an entry that declares any component field is a conflict, and the plugin fails to load. The table shows each combination of `strict`, `plugin.json`, and the entry's component fields.

| `strict` | `plugin.json` | Entry component fields | Result |
| :- | :- | :- | :- |
| any | absent | any | The entry is the manifest |
| `true`, the default | present | any | `plugin.json` is the authority. Claude Code appends the entry's component fields to it, except `hooks`, whose matchers [replace the manifest's per event](/docs/en/plugins/manifest-reference#how-entry-fields-combine-with-plugin-json) |
| `false` | present | none | `plugin.json` is the manifest, as with `true` |
| `false` | present | one or more | Conflict. The plugin fails to load with `Plugin <name> has conflicting manifests: both plugin.json and marketplace entry specify components` |

## Plugin sources

A plugin entry's `source` says where Claude Code fetches that one plugin from. It's either a relative path string or an object whose own `source` key names the type, so an entry looks like `"source": { "source": "github", "repo": "your-org/formatter" }`.

The table lists each plugin source type and its fields.

| Type | Fields | Notes |
| :- | :- | :- |
| Relative path | the string itself | A directory inside the marketplace, resolved from the marketplace root. Must start with `./`, unless you write a [bare name under `metadata.pluginRoot`](#relative-path-plugin-source). `"."` on its own means the root itself |
| `github` | `repo`, `ref`, `sha` | GitHub repository in `owner/repo` form |
| `url` | `url`, `ref`, `sha` | Any git repository by URL |
| `git-subdir` | `url`, `path`, `ref`, `sha` | One subdirectory of a git repository, fetched with a sparse checkout |
| `npm` | `package`, `version`, `registry` | npm registry package or tarball link, fetched with your npm client and unpacked without running install scripts |
| `archive` | `url`, `sha256` | Zip archive over HTTPS |
| `command` | `command`, `timeout`, `mode` | Directory printed by a command Claude Code runs on the user's machine |

The names `url` and `github` are also [marketplace source](#marketplace-sources) types, where `url` means a direct link to a `marketplace.json` file rather than a git repository. `git` exists only as a marketplace source, and `npm` exists as both. `git-subdir`, `archive`, and `command` exist only as plugin sources.

Use a relative path for a plugin in a subdirectory of the marketplace repository itself. Use `git-subdir` for a subdirectory of some other repository.

`github`, `url`, and `git-subdir` sources share the `ref` and `sha` fields:

* **`ref`**: a branch or tag. Defaults to the repository's default branch.
* **`sha`**: a full 40-character lowercase commit SHA. When you set both `ref` and `sha`, Claude Code checks out `sha`. On most git hosts, including GitHub, GitLab, and Bitbucket, this means installation succeeds even if the branch or tag named by `ref` has since been deleted upstream, as long as the commit is still reachable from the repository. Some servers, such as AWS CodeCommit, don't support fetching commits by SHA. On those servers the `ref` must still exist and the pinned commit must be reachable from it.

For how each type is fetched, cached, and versioned, see [Plugin loading reference](/docs/en/plugins/loading).

### Relative path plugin source

The path resolves from the marketplace root. `./plugins/formatter` is `<root>/plugins/formatter` even though the marketplace file is in `<root>/.claude-plugin/`.

A path containing `..` fails validation. On macOS and Linux, Claude Code refuses an entry path that contains a backslash anywhere after the leading `./`, so write the path with forward slashes.

```json theme={null}
{ "name": "formatter", "source": "./plugins/formatter" }
```

A relative path resolves only when Claude Code has the marketplace's files, so check the [marketplace source](#marketplace-sources) type:

* **`github`, `git`, `file`, and `directory`**: Claude Code has the marketplace's files.
* **`url`**: Claude Code fetches only `marketplace.json`, so relative paths can't resolve. Give each plugin an object source instead, such as `github` or `git-subdir`.
* **`settings`**: relative paths are rejected outright.

#### Git submodules in the marketplace repository

When Claude Code clones a marketplace repository, it fetches only the git submodules that hold plugin files. Requires Claude Code v2.1.295 or later.

Earlier versions fetch every submodule, nested ones included. If the repository has a large submodule, Claude Code can then run past the [clone timeout](/docs/en/plugins/troubleshooting#git-clone-timed-out-after-120s) while fetching it.

For a plugin in a subdirectory, such as `./plugins/formatter`, Claude Code fetches a submodule in these cases:

* **The plugin is inside the submodule**: the submodule is the plugin's directory or a directory above it
* **The submodule is inside the plugin**: the submodule is anywhere under the plugin's directory
* **A symbolic link points into the submodule**: a link committed to the repository has its target in the submodule

A plugin at the marketplace root, with `"source": "./"`, gets every submodule in the repository or none of them. Claude Code fetches every submodule when one of these points into any submodule:

* **A component directory**: a directory at the root that holds plugin components, such as `skills/`, `hooks/`, or `bin/`
* **A path in the plugin's configuration**: a path in the plugin's marketplace entry, in its `plugin.json`, or in a config file such as `.mcp.json` or `hooks/hooks.json`
* **A symbolic link**: a link committed to the repository
* **Text in the plugin's files**: a submodule's path, such as `vendor/tool`, written in a config file or in a file under a component directory

When none of them does, Claude Code fetches no submodule for that plugin. A repository that is both a project and a plugin often has submodules that only the project's build uses, and this rule leaves them out.

Claude Code also fetches every submodule where it can't tell which ones hold plugin files, such as:

* **A `SKILL.md` at the root**: the whole repository is then one skill's directory
* **A file Claude Code can't read**: the marketplace file, one of the plugin's config files, or `.gitmodules`

If you add a marketplace with `--sparse`, or its source sets `sparsePaths`, Claude Code checks out only the directories named there and fetches no submodule. Earlier versions do the same.

To keep a submodule your plugins don't use out of the clone, see [Keep unused submodules out of the clone](/docs/en/plugins/create-marketplace#keep-unused-submodules-out-of-the-clone).

#### Bare names under pluginRoot

A bare name is a single directory name with no `/`, such as `"formatter"`. To write bare names instead of `./` paths, set [`metadata.pluginRoot`](#top-level-fields) to the directory they resolve under. With `"pluginRoot": "./plugins"`, `"source": "formatter"` resolves to `./plugins/formatter`.

`metadata.pluginRoot` has these limits:

* It must itself be a relative path inside the marketplace.
* It has no effect on a source that already starts with `./`.
* A source that contains a `/`, such as `team-a/formatter`, isn't a bare name and still needs the `./` prefix.

### github plugin source

`repo` takes `owner/repo`. `ref` and `sha` are optional.

```json theme={null}
{
  "name": "formatter",
  "source": {
    "source": "github",
    "repo": "your-org/formatter",
    "ref": "v2.0.0",
    "sha": "a1b2c3d4e5f6a7b8c9d0e1f2a3b4c5d6e7f8a9b0"
  }
}
```

### url plugin source

`url` is a full git URL: `https://`, `http://`, `file://`, or `git@`. A `.git` suffix isn't required, so Azure DevOps and AWS CodeCommit URLs work as written. This type doesn't take `owner/repo` shorthand.

```json theme={null}
{
  "name": "formatter",
  "source": {
    "source": "url",
    "url": "https://gitlab.example.com/your-group/formatter.git",
    "ref": "main"
  }
}
```

### git-subdir plugin source

The `url` field accepts a full git URL or GitHub `owner/repo` shorthand. The `path` field is the subdirectory that contains the plugin, and Claude Code installs only that subdirectory. With an `https` or SSH URL and a host that supports [partial clones](https://git-scm.com/docs/partial-clone), a plugin in a large monorepo can install without downloading most of the repository's other files.

```json theme={null}
{
  "name": "formatter",
  "source": {
    "source": "git-subdir",
    "url": "https://github.com/your-org/monorepo.git",
    "path": "tools/formatter"
  }
}
```

### npm plugin source

An `npm` source takes these fields:

* `package`: a registry package name such as `@<SCOPE>/<NAME>`, a name with a version appended such as `@<SCOPE>/<NAME>@2.0.0`, or an `https` link to the package's tarball file
* `version`: a version, a semver range, or a dist-tag, used when `package` is a package name with no version appended. Omit it to fetch `latest`
* `registry`: a registry URL for a package that isn't on the default registry

Claude Code fetches the package with your npm client. The package's install scripts, such as `preinstall` or `postinstall`, never run, and its dependencies aren't installed during the fetch. If the package has a supported lockfile beside its `package.json`, Claude Code installs those [Node.js package dependencies](/docs/en/plugins/loading#node-js-package-dependencies) in a separate step, also with scripts disabled.

Claude Code checks the `package` value before fetching anything. A refused value fails the install with a message that names the value and the reason. The refused values include:

* **A git address, a folder or `file:` path, or an `npm:` alias**: use a [`github`, `url`, or `git-subdir` source](#plugin-sources) for a git repository, a relative path for a folder in the marketplace, and the package's own name for an alias
* **A tarball link on github.com, gist.github.com, gitlab.com, bitbucket.org, or git.sr.ht**: refused even when the link is a GitHub release download, unless it's a GitLab npm registry link under `gitlab.com/api/v4/`
* **A tarball link over `http`**: refused unless it points at the installing user's own default npm registry

The `registry` URL must use `https` unless it is the installing user's own default npm registry. With any other `http` registry, the install fails before npm contacts it.

```json theme={null}
{
  "name": "formatter",
  "source": {
    "source": "npm",
    "package": "@<SCOPE>/<NAME>",
    "version": "^2.0.0",
    "registry": "https://npm.example.com"
  }
}
```

### archive plugin source

`url` must use `https://` and can't point at a loopback, link-local, or cloud-metadata host. For the size, timeout, redirect, and extraction limits on the download, see [Stay within the download limits for hosted files](/docs/en/plugins/host-marketplace#stay-within-the-download-limits-for-hosted-files).

The plugin root may be at the top of the zip or one directory down.

`sha256` is the archive's digest as 64 hex characters, uppercase or lowercase. When you set it, Claude Code refuses a download that doesn't match.

```json theme={null}
{
  "name": "formatter",
  "source": {
    "source": "archive",
    "url": "https://artifacts.example.com/formatter-2.0.0.zip",
    "sha256": "6bfa50e3d2e00c052b46abe51fff89346ac803e45771f76dcf6df1ab74cca5e1"
  }
}
```

### command plugin source

Use a `command` source when a tool installed on the user's machine produces the plugin directory, such as an IDE that renders its plugin for the toolchain the user has selected. Claude Code runs the command when the user installs or updates the plugin, and [again once per session](/docs/en/plugins/loading#when-a-command-source-re-runs), so users get the tool's changed output without reinstalling.

A `command` source takes these fields:

* `command`: a shell command that prints the plugin directory's absolute path as one line and exits 0. Write it as printable ASCII, at most 500 characters, with no run of four or more spaces.
* `timeout`: a whole number of seconds from 1 to 600. Defaults to 60.
* `mode`: `copy`, the default, or `link`. See [Copy mode and link mode](#copy-mode-and-link-mode).

```json theme={null}
{
  "name": "formatter",
  "source": {
    "source": "command",
    "command": "my-tool claude-plugin-path",
    "timeout": 120
  }
}
```

For when users are asked to accept the command, see [Install from your shell](/docs/en/plugins/install#install-from-your-shell) and [How users accept a headersHelper command](/docs/en/plugins/host-marketplace#how-users-accept-a-headershelper-command). For what users see after you change it, see [Change the command of a command source](/docs/en/plugins/host-marketplace#change-the-command-of-a-command-source). Administrators turn command sources off with [`disableCommandPluginSources`](/docs/en/settings-reference#disablecommandpluginsources).

#### What the command must do

Write the command to meet these requirements:

* **Shell and working directory**: Claude Code runs the command through `sh`, or through `cmd.exe` on Windows, from the user's home directory. Give an absolute path or a command on `PATH`.
* **Output**: print exactly one line on stdout, the absolute path of the plugin directory, and exit 0 within `timeout` seconds.
* **Directory contents**: the directory holds the complete plugin by the time the command exits. The path can differ from one run to the next.

#### Output that fails the install or update

The install or update fails when the command exits non-zero, runs longer than `timeout`, or prints anything other than one absolute path. It also fails when the printed directory is one of these:

* **No plugin content**: the printed directory has no plugin content at its top level, such as a `.claude-plugin/` directory or a `skills/`, `commands/`, `agents/`, or `hooks/` directory.
* **The session's own directory**: the printed directory is the one Claude Code was started in, or one of its parents.
* **A network path**: on Windows, the printed path is a UNC path.
* **Too large to copy**: in copy mode, the directory is larger than 256 MiB or has more than 20,000 entries.

#### Copy mode and link mode

`mode` decides whether Claude Code copies the printed directory or uses it in place:

* **`copy`**: Claude Code copies the directory into the plugin cache and derives the [plugin version](/docs/en/plugins/loading#how-claude-code-computes-the-version) from a hash of the copied files. Your tool can delete or rewrite the directory after the command exits. A re-run that produces identical files counts as up to date.
* **`link`**: Claude Code fills the plugin's cache entry with a link to each top-level entry of the printed directory and loads the files in place. Nothing is copied, file contents aren't hashed, and the size limits don't apply. Use it for a directory too large to copy, such as a rendered SDK export.

A link-mode plugin has these requirements:

* **Keep the directory in place**: Claude Code loads the plugin through the links at every startup, so the printed directory must stay where it is for as long as the plugin stays installed.
* **Print a different path to signal new content**: the version comes from the printed directory's real path and its top-level entries, not from the files inside them.
* **Keep top-level symlinks inside the directory**: the install fails if a top-level entry is a symlink that points outside the printed directory.
* **Include `node_modules`**: Claude Code skips the [Node.js package dependency install](/docs/en/plugins/loading#node-js-package-dependencies) for a link-mode plugin, so print a directory that already contains the packages the plugin needs.
* **Sessions started inside the directory**: a session started in the printed directory or anywhere below it doesn't load the plugin.
* **Not on Windows**: Claude Code refuses to install a link-mode plugin on Windows. Declare `"mode": "copy"` there.

## Marketplace sources

A marketplace source says where Claude Code fetches a `marketplace.json` from. The CLI builds one for you when you add a marketplace, and you write one yourself in settings:

* **[`claude plugin marketplace add`](/docs/en/plugins/cli-reference)**: Claude Code builds the source from the string you pass.
* **[`extraKnownMarketplaces`](/docs/en/settings-reference#extraknownmarketplaces)**: you write the source yourself as the `source` object.
* **[`strictKnownMarketplaces`](/docs/en/settings-reference#strictknownmarketplaces) and [`blockedMarketplaces`](/docs/en/plugins/org#restrict-what-users-can-install)**: administrators write sources in these two policy lists. `strictKnownMarketplaces` is the allowlist and `blockedMarketplaces` is the blocklist.

The type names `url`, `git`, and `github` mean something different in a marketplace source than in a [plugin source](#plugin-sources):

| Type name | As a marketplace source | As a plugin source |
| :- | :- | :- |
| `url` | A direct link to a `marketplace.json` file, with fields `url`, `headers`, and `headersHelper` | A git repository to clone, with fields `url`, `ref`, and `sha` |
| `git` | A git repository to clone, with fields `url`, `ref`, `path`, and `sparsePaths` | Doesn't exist |
| `github` | A GitHub repository, with fields `repo`, `ref`, `path`, and `sparsePaths` | A GitHub repository, with fields `repo`, `ref`, and `sha`, and no `path` |

The table lists every marketplace source type with its fields, the `claude plugin marketplace add` input that produces it, and what it does in each of the three settings keys.

| Type | Fields | `marketplace add` input | `extraKnownMarketplaces` | `strictKnownMarketplaces` | `blockedMarketplaces` |
| :- | :- | :- | :- | :- | :- |
| `url` | `url`, `headers`, `headersHelper` | An `http://` or `https://` URL that doesn't match a git form | Loads | Allows the same URL | Blocks the same URL |
| `github` | `repo`, `ref`, `path`, `sparsePaths` | `owner/repo`, `owner/repo@ref`, or `owner/repo#ref` | Loads | Allows the same `repo`, `ref`, and `path`. `repo` may be `owner/*` | Blocks the same, and a `git` URL to the same repository |
| `git` | `url`, `ref`, `path`, `sparsePaths` | A `user@host:path` URL, or an `http://` or `https://` URL that ends in `.git`, contains `/_git/`, or names a github.com or gitlab.com repository. `#ref` pins a ref | Loads | Allows the same URL, `ref`, and `path` | Blocks the same, and other spellings of the same github.com repository |
| `npm` | `package` | Not produced | Fails to load: `NPM marketplace sources not yet implemented` | Parses but matches nothing, because nothing registers an `npm` marketplace | Parses but matches nothing |
| `file` | `path` | A path to a `.json` file | Loads | Allows the same path | Blocks the same path |
| `directory` | `path` | A path to a directory | Loads | Allows the same path | Blocks the same path |
| `settings` | `name`, `plugins`, `owner` | Not produced | Loads | Allows an entry with the same `name` and identical `plugins` | Blocks the same `name` |
| `skills-dir` | none | Not produced | Fails to load: `Unsupported marketplace source type` | Allows [skills-directory plugins](/docs/en/plugins/org#keep-skills-directory-plugins-loading). See [Source values valid only in policy lists](#source-values-valid-only-in-policy-lists) | Stops skills-directory plugins from loading |
| `hostPattern` | `hostPattern` | Not produced | Fails to load: `Unsupported marketplace source type` | Allows `github`, `git`, and `url` sources whose host matches | Blocks those sources |
| `pathPattern` | `pathPattern` | Not produced | Fails to load: `Unsupported marketplace source type` | Allows `file` and `directory` sources whose `path` matches | Blocks those sources |

### Fields by type

The table lists each marketplace source field that has a default, a constraint, or a meaning specific to its type.

| Field | Types | Description |
| :- | :- | :- |
| `url` | `url` | Link to the `marketplace.json` file. Claude Code downloads only that file, so the marketplace's plugins can't use [relative-path sources](#relative-path-plugin-source). See [Stay within the download limits for hosted files](/docs/en/plugins/host-marketplace#stay-within-the-download-limits-for-hosted-files) for the size, timeout, and redirect limits |
| `url` | `git` | The git repository to clone |
| `headers` | `url` | Map of HTTP headers Claude Code sends with the fetch, for authenticated hosts |
| `headersHelper` | `url` | Command that prints headers whose values are too short-lived to list in `headers`. Requires Claude Code v2.1.238 or later. See [Authenticate archive downloads](/docs/en/plugins/host-marketplace#authenticate-archive-downloads) |
| `repo` | `github` | In `marketplace add` and `extraKnownMarketplaces`, `repo` must name one repository. `marketplace add` rejects `owner/*` as not a valid `owner/repo` shorthand; in `extraKnownMarketplaces` Claude Code takes it literally and the clone fails |
| `ref` | `github`, `git` | Branch, tag, or the full lowercase SHA of a commit on a branch or tag. Defaults to the repository's default branch. A SHA requires Claude Code v2.1.324 or later and is refused for a marketplace with a [reserved name](#reserved-names), such as `claude-plugins-official` |
| `path` | `github`, `git` | The marketplace file's path inside the repository. Defaults to `.claude-plugin/marketplace.json` |
| `path` | `file` | The marketplace file itself. Claude Code reads it in place and takes the directory two levels up as the marketplace root, so keep the file at `<root>/.claude-plugin/marketplace.json` |
| `path` | `directory` | The marketplace root, the directory that contains `.claude-plugin/marketplace.json` |
| `sparsePaths` | `github`, `git` | Array of directories for a sparse checkout, such as `[".claude-plugin", "plugins"]`. `claude plugin marketplace add --sparse` sets it |
| `skipLfs` | `github`, `git` | Accepted and has no effect. See [Keep plugin files out of Git LFS](/docs/en/plugins/host-marketplace#keep-plugin-files-out-of-git-lfs) |
| `name` | `settings` | Must equal the `extraKnownMarketplaces` key and can't be a [reserved name](#reserved-names) |
| `plugins` | `settings` | The inline catalog, with no hosted file. Each item takes `name`, `source`, `description`, `version`, `strict`, [`engines`](#plugin-entries), `headers`, and `headersHelper`. Write each item's `source` as an object type, because a relative path has no repository to resolve against |

To keep refreshes and auto-updates from moving a `github` or `git` marketplace off a commit you've reviewed, set `ref` to that commit's full SHA, as in this source:

```json theme={null}
{ "source": "github", "repo": "acme-corp/plugins", "ref": "a1b2c3d4e5f6a7b8c9d0e1f2a3b4c5d6e7f8a9b0" }
```

Update Claude Code on every machine first, because versions before v2.1.324 can't load a marketplace pinned this way. A plugin entry with its own remote source can still update, so pin that entry too, such as with [`sha`](#plugin-sources) on a `github`, `url`, or `git-subdir` source.

### Source values valid only in policy lists

`hostPattern`, `pathPattern`, `skills-dir`, and the `owner/*` form of `repo` are valid only in the two policy lists, `strictKnownMarketplaces` and `blockedMarketplaces`:

* **`hostPattern` and `pathPattern`**: regular expressions Claude Code tests against a source before it fetches from it.
* **`skills-dir`**: not a source. If you set `strictKnownMarketplaces` without a `{"source": "skills-dir"}` entry, [skills-directory plugins](/docs/en/plugins/org#keep-skills-directory-plugins-loading) stop loading. If you lock any customization type with [`strictPluginOnlyCustomization`](/docs/en/settings-reference#strictpluginonlycustomization), they stop loading whether or not the entry is present.
* **`owner/*`**: as a `github` `repo` value, matches every repository under exactly that GitHub owner. Requires Claude Code v2.1.223 or later.

For match order, exact-`ref` semantics, and recipes, see [Manage plugins for your organization](/docs/en/plugins/org#restrict-what-users-can-install).

### Source objects in settings

An `extraKnownMarketplaces` value is a map from marketplace name to an object with `source`. This entry registers a marketplace from a git repository at its `main` branch:

```json theme={null}
{
  "extraKnownMarketplaces": {
    "your-marketplace": {
      "source": {
        "source": "git",
        "url": "https://git.example.com/your-org/your-marketplace.git",
        "ref": "main"
      }
    }
  }
}
```

`strictKnownMarketplaces` and `blockedMarketplaces` are arrays of source objects. This allowlist admits one GitHub owner and one internal host:

```json theme={null}
{
  "strictKnownMarketplaces": [
    { "source": "github", "repo": "your-org/*" },
    { "source": "hostPattern", "hostPattern": "^git\\.example\\.com$" }
  ]
}
```

## Validation messages

`claude plugin validate <path>` takes the marketplace root or the marketplace file itself. To have that file [validated as a marketplace](/docs/en/plugins/cli-reference#validate-a-manifest-file) rather than a plugin manifest, name it `marketplace.json`. For exit codes and `--strict`, see [plugin validate](/docs/en/plugins/cli-reference#plugin-validate).

A message names a plugin entry by its index, written as `plugins.1.source` or `plugins[1].source`. A message prefixed with an entry index and `plugin.json →`, such as `plugins[2] plugin.json →`, is about that plugin's files. For fixes to some of those messages, see [`claude plugin validate` reports errors](/docs/en/plugins/troubleshooting#claude-plugin-validate-reports-errors).

Warnings that mention Claude Desktop flag names that Claude Desktop rejects.

The table maps marketplace-level messages to the field each is about.

| Message | Level | Field |
| :- | :- | :- |
| `Marketplace must have a name` | Error | `name` is empty |
| `Marketplace name cannot contain spaces. Use kebab-case (e.g., "my-marketplace")` | Error | `name` |
| `Marketplace name cannot contain path separators (/ or \), ".." sequences, or be "."` | Error | `name` |
| `Marketplace name impersonates an official Anthropic/Claude marketplace` | Error | `name`. See [Reserved names](#reserved-names) |
| `Marketplace name cannot contain control or bidirectional-formatting characters` | Error | `name` contains a control character, such as an escape or a newline, or a Unicode bidirectional-formatting character |
| `Marketplace name "inline" is reserved for --plugin-dir session plugins`, and the `builtin`, `skills-dir`, `synced`, and `claude-plugin-test` variants | Error | `name` |
| `Author name cannot be empty` | Error | `owner.name` |
| `Plugin name cannot contain spaces. Use kebab-case (e.g., "my-plugin")` | Error | `plugins[i].name` |
| `Plugin name cannot contain control or bidirectional-formatting characters` | Error | `plugins[i].name` |
| `Plugin name "x" is reserved: it passes as one of Anthropic's own` | Error | `plugins[i].name`. See the manifest's [`name`](/docs/en/plugins/manifest-reference#name) for the reserved names |
| `Plugin name "x" reads as one of Anthropic's own` | Warning | `plugins[i].name` |
| `Claude Code cannot install plugins from marketplace "x". Each part of a plugin id (plugin@marketplace) may use only the letters a-z and A-Z, digits, ".", "_" and "-", and must start with a letter or digit. Change the marketplace's "name".` | Error | `name` |
| `Claude Code cannot install plugin "x". Each part of a plugin id (plugin@marketplace) may use only the letters a-z and A-Z, digits, ".", "_" and "-", and must start with a letter or digit. Change this entry's "name".` | Error | `plugins[i].name` |
| `Duplicate plugin name "x" found in marketplace` | Error | Two entries share a `name` |
| `Must be a version range such as ">=2.1.0"; got "<value>". It will be ignored at load time.` | Error | `plugins[i].engines.claude-code` |
| `plugins.i.source: Invalid input` | Error | The entry's `source` matches no type. See [Invalid input on a source](#invalid-input-on-a-source) |
| `plugins.i.source: Invalid string: must start with "./"` | Error | A relative-path `source` without the leading `./`. Before v2.1.285, this mistake printed `Invalid input` instead |
| `plugins[i].source: Path contains "..": <path>` | Error | A relative `source` that escapes the marketplace root |
| `source.source: 'unsupported' is a parse-time placeholder and cannot be authored` | Error | `plugins[i].source` |
| `Plugin "x" sets headersHelper but is not "strict": false` | Error | `plugins[i].headersHelper`, on an `archive` entry |
| `chain does not resolve (<reason>) — target must be a name in plugins[], a key in renames, or null` | Error | `renames.<old>` |
| `target "x" is not a valid plugin name (PluginIdSchema)` | Error | `renames.<old>` |
| `<path> is a link. Claude Code may unpack the plugin's MCP bundles through it and write outside the plugin. Delete it.` | Error | `plugins[i].source`, when the plugin ships a link at or inside a `.mcpb-cache` folder |
| `Unknown field 'x'. Claude Code ignores it at load time.` | Warning | The named key at the top level, under `metadata`, in an entry, or under an entry's `relevance` |
| `'engines' must be an object such as { "claude-code": ">=2.1.0" }; got <type>. It will be ignored at load time.` | Warning | `plugins[i].engines` |
| `The file-path and array forms are not yet supported in a marketplace entry` | Warning, or Error when the message says the plugin won't load | `plugins[i].hooks`. See [Hooks in an entry](#hooks-in-an-entry) |
| `Marketplace has no plugins defined` | Warning | `plugins` is empty |
| `Plugin "x" sets headers/headersHelper, which only apply to "archive" sources; they have no effect on this entry.` | Warning | `plugins[i].headers` or `plugins[i].headersHelper`, on an entry whose `source` isn't `archive` |
| `Plugin "x" fetches its archive with a headersHelper but sets no sha256 pin` | Warning | `plugins[i].source.sha256` |
| `Header "x" is a request-routing/identity header that catalog entries may not set; Claude Code drops it at download time.` | Warning | `plugins[i].headers.<name>` |
| `Local source "x" is or traverses a symlink, so <path> was not read` | Warning | `plugins[i].source` |
| `No marketplace description provided. Adding a description helps users understand what this marketplace offers` | Warning | `description` |
| `Entry declares version "x" but <path>/plugin.json says "y". At install time, plugin.json wins` | Warning | `plugins[i].version`, on a relative-path entry |
| `'relevance' must be an object containing topic and signals; got <type>. It will be ignored at load time.` | Warning | `plugins[i].relevance` |
| `'metadata' must be a free-form object; got <type>. It will be ignored at load time.` | Warning | `plugins[i].metadata` |
| `'experimental' must be an object containing component declarations; got <type>. It will be ignored at load time.` | Warning | `plugins[i].experimental` |
| `Marketplace name "x" is reserved in Claude Desktop` | Warning | `name` is `org`, `org-provisioned`, or `unknown`. Claude Desktop rejects the marketplace |
| `Marketplace name "x" is not accepted by Claude Desktop (letters, digits, ".", "_", "-"; must start alphanumeric; max 128 chars)` | Warning | `name`. Claude Desktop rejects the marketplace |
| `Plugin name "x" is not accepted by Claude Desktop (letters, digits, ".", "_", "-"; must start alphanumeric; max 128 chars)` | Warning | `plugins[i].name`. Claude Desktop drops the entry |

### Invalid input on a source

`Invalid input` on a `source` means the object matched no source type. Check for these causes:

* An `npm` `package` containing `..`
* A `source` type that isn't one of the [plugin sources](#plugin-sources)
* A known type with a required field missing or of the wrong type, such as `github` without `repo`

A relative path that doesn't start with `./`, other than `"."` or a [bare name under `metadata.pluginRoot`](#relative-path-plugin-source), fails with `Invalid string: must start with "./"`. Before v2.1.285, it printed `Invalid input` like the causes above.

### Failures that validation doesn't catch

After `claude plugin validate` passes, you can still see errors when you install or load a plugin, such as a failure to fetch its `source`.

[`claude plugin list`](/docs/en/plugins/cli-reference#plugin-list) shows a plugin that failed to load with its error, and [Troubleshoot plugins](/docs/en/plugins/troubleshooting) covers the load-time strings.

## Next steps

* [Create a marketplace](/docs/en/plugins/create-marketplace): build a marketplace from these fields and install from it locally
* [Host and maintain a marketplace](/docs/en/plugins/host-marketplace): where to put the file and how users receive changes
* [Plugin manifest reference](/docs/en/plugins/manifest-reference): the `plugin.json` fields an entry can override
* [Manage plugins for your organization](/docs/en/plugins/org): allowlist and blocklist recipes that use these source values