# Measure plugin cost and usage
Source: https://code.claude.com/docs/en/plugins/measure

Measure a Claude Code plugin's token cost, find where its usage shows up, and pick the telemetry events for organization-wide plugin questions.

An enabled plugin can add tokens to every session, including sessions that don't use it. Those tokens count against the user's usage. This page shows how to measure that cost, lower it, and tell whether the plugin is still being used.

This page is for plugin authors and maintainers. If you administer Claude Code for an organization, [Measure across a fleet](#measure-across-a-fleet) covers the same questions across every machine.

> [!NOTE]
>
> These cases are covered on other pages:
>
> * **Testing how reliably the plugin changes Claude's behavior**: see [Test plugins with evals](/docs/en/plugin-evals)
> * **Trimming your own session's context**: see [Manage installed plugins](/docs/en/plugins/install#manage-installed-plugins) and the [context window](/docs/en/context-window) page

Start with [Measure what a plugin costs](#measure-what-a-plugin-costs).

## Measure what a plugin costs

To see what a plugin adds to Claude's context, run [`claude plugin details`](/docs/en/plugins/cli-reference#plugin-details) with the plugin's name. You run it in your shell, not at the prompt of a running Claude Code session. The plugin has to be loaded: installed, in a skills directory, or passed with `--plugin-dir` in the same command, as in `claude --plugin-dir ./formatter plugin details formatter`.

This example reads an installed plugin named `formatter` that has two skills, a command, an agent, a hook, and an MCP server:

```bash theme={null}
claude plugin details formatter
```

```text theme={null}
formatter 1.0.0
  Description: Formats and lints code on save
  Source: formatter@my-marketplace

Component inventory
  Skills (3)  format-all, format-code, lint-fix
  Agents (1)  style-reviewer
  Hooks (1)  PostToolUse  (harness-only — no model context cost)
  MCP servers (1)  formatter-tools  (tool schemas resolved at runtime; not counted)
  LSP servers (0)

Permissions
  Hook PostToolUse: ${CLAUDE_PLUGIN_ROOT}/scripts/format.sh

Projected token cost
  Always-on:   ~146 tok   added to every session

Per-component (rounded)
  component       always-on  on-invoke
  format-code           ~40        ~30
  lint-fix              ~50        ~30
  style-reviewer        ~40        ~40
  format-all           < 20        ~30

  On-invoke cost is paid each time a skill or agent fires.
  Token counts are estimates and may differ from actual usage.
```

These parts of the output help you measure cost:

* **Component inventory**: what Claude Code found in the plugin. Commands are counted with skills, so `format-all` appears under `Skills`. Hooks and MCP servers get no cost estimate and no per-component row; to see what a plugin's MCP tools add, run `/context` in a session with the plugin enabled and read the `MCP tools` category.
* **Always-on**: the tokens that the names and descriptions of the plugin's skills, agents, and commands add to every session where the plugin is enabled, whether or not anything runs. This is the number every user carries, and the one to reduce.
* **Per-component**: each row splits one skill, agent, or command into its always-on share and its on-invoke cost, which is the body that loads only when that component runs. Use the always-on column to find which component contributes most.

### Lower the always-on figure

If you maintain the plugin, these changes reduce what it adds to every session. If you only use it, your options are to disable or uninstall it; see [Manage installed plugins](/docs/en/plugins/install#manage-installed-plugins).

The always-on figure comes from the names of skills, agents, and commands plus their `description` and `when_to_use` frontmatter. You can lower it in the following ways:

* Shorten skill and agent descriptions.
* Split a large plugin so users install only the components they need.

A skill's description is also what Claude matches a request against, so a shorter one can stop the skill triggering. After you trim descriptions, check triggering with a [`tool_used: Skill` grader](/docs/en/plugin-evals#write-a-case-manually) in your eval suite.

For what each component type contributes, see [plugin components](/docs/en/plugins/components).

### Cost shown to users before install

Plugins in the official marketplace show their cost to users before install. In `/plugin`, when a user browses a marketplace's plugin list and selects a plugin, the details pane shows a **Context cost** section with an `Every turn:` line and a `When invoked:` line. When the always-on figure is 2,000 tokens or more, the `Every turn:` line appears highlighted.

A plugin in your own marketplace has no **Context cost** section.

## Check whether a plugin is used

Claude Code doesn't report a plugin's usage back to its author. Usage is recorded on the machine of each person who installed the plugin, so what you can learn depends on your relationship to those people:

* **You administer Claude Code for their organization**: the OpenTelemetry events and the Analytics API count installs and skill activations across every machine. See [Measure across a fleet](#measure-across-a-fleet).
* **They're teammates you can ask**: each user's own Claude Code shows them whether they still use the plugin, in four places: the [`/plugin` panel](#not-used-recently-in-/plugin), [`/skill-doctor`](#find-skills-that-never-run), [`/doctor`](#unused-plugins-in-/doctor), and [`/usage`](#usage-share-in-/usage). All four are commands the user runs at the Claude Code prompt in a session on their own machine.
* **Neither**: you have no usage signal from Claude Code for that plugin.

For usage of a plugin listed in Anthropic's directory, see [Track published plugin usage](https://claude.com/docs/connectors/building/after-publishing#track-published-plugin-usage) on claude.com.

### Not used recently in `/plugin`

On the **Installed** tab of `/plugin`, an enabled marketplace plugin the user installed moves under a **Not used recently** header after at least 14 days and 10 sessions unused. The plugin's details also show a last-used time.

The **Not used recently** header never appears for:

* Plugins loaded with `--plugin-dir` or from a skills directory
* Plugins enabled through managed settings, or mounted from a [seed directory](/docs/en/plugins/org#seed-containers-and-ci)
* Plugins that include a theme, output style, monitor, or workflow, because those are in use without a tracked invocation
* Plugins the user marked as favorites

A plugin's [language server](/docs/en/plugins/components#lsp-servers) counts as used when it delivers diagnostics or answers a code navigation request, so an LSP plugin whose server is active in your sessions isn't listed as unused.

When the user's organization sets [`strictKnownMarketplaces`](/docs/en/plugins/org#restrict-what-users-can-install), neither the header nor the last-used time appears.

### Find skills that never run

Run `/skill-doctor` to see what each of your skills costs and how often it gets used. It flags skills that are in Claude's skill listing but have never been invoked, including skills from plugins.

In an interactive session, the report opens in the `/plugin` manager's **Stats** tab. See [Find unused skills](/docs/en/skills#find-unused-skills) for what the report covers and where it's available.

### Unused plugins in `/doctor`

The `/doctor` checkup lists each user-installed skill, MCP server, and plugin, and recommends disabling the ones that were not used. See [`/doctor` in the commands reference](/docs/en/commands#all-commands).

### Usage share in `/usage`

On a Pro, Max, Ultra, Team, or Enterprise plan, the `/usage` breakdown attributes recent usage to skills, subagents, plugins, and MCP servers as a share of the total. See [Using the `/usage` command](/docs/en/costs#using-the-/usage-command).

## Measure across a fleet

If you administer Claude Code for an organization, you can measure plugin cost and usage across every machine from either of these sources:

* **OpenTelemetry events**: Claude Code exports these to your own backend once you [configure an exporter](/docs/en/monitoring-usage). See [OpenTelemetry events for plugin installs and use](#pick-the-opentelemetry-event-for-each-question).
* **Analytics API**: served from Anthropic's records, with no exporter needed. See [Query the Analytics API](#query-the-analytics-api).

### OpenTelemetry events for plugin installs and use

These OpenTelemetry events and attributes answer each plugin question from your backend:

| Question | OpenTelemetry event or attribute |
| :- | :- |
| Which plugins get installed, and from where | [`claude_code.plugin_installed`](/docs/en/monitoring-usage#plugin-installed-event) |
| Which plugins are active in how many sessions | [`claude_code.plugin_loaded`](/docs/en/monitoring-usage#plugin-loaded-event), one per enabled plugin at session start |
| Which skills activate, and which plugin owns them | [`claude_code.skill_activated`](/docs/en/monitoring-usage#skill-activated-event), with `plugin.name` and `marketplace.name` for plugin skills |
| What a plugin's hooks report | [`claude_code.hook_plugin_metrics`](/docs/en/monitoring-usage#hook-plugin-metrics-event), emitted only for hooks in official-marketplace plugins |
| What a plugin costs in API spend | `plugin.name` and `marketplace.name` on the [cost counter](/docs/en/monitoring-usage#cost-counter), set when the active skill or subagent belongs to a plugin |

### Redacted plugin names in your backend

Plugins from [official-tier marketplaces](/docs/en/plugins/security#marketplace-tiers) report their plugin name and marketplace name to your backend verbatim. For other plugins that aren't built in, plugin and skill events redact or omit `plugin.name` and `marketplace.name` by default. This includes plugins from your organization's own marketplace.

To get real names on some events, set the [`OTEL_LOG_TOOL_DETAILS`](/docs/en/monitoring-usage#common-configuration-variables) environment variable to `1` on the machines that export telemetry, for example in the `env` block of the same [managed settings](/docs/en/monitoring-usage#administrator-configuration) that configure the exporter:

| Event | Default | With `OTEL_LOG_TOOL_DETAILS=1` |
| :- | :- | :- |
| `plugin_loaded` | `plugin.name` and `marketplace.name` are the literal string `third-party` | Real names |
| `plugin_installed`, `skill_activated` | `plugin.name` and `marketplace.name` omitted; on `skill_activated`, `skill.name` is `custom_skill` | Real names |
| Cost counter | `plugin.name` is `third-party` or [the real name](/docs/en/monitoring-usage#cost-counter); `marketplace.name` absent | Real `plugin.name`; `marketplace.name` still absent |

On `plugin_loaded`, `plugin_id_hash` still identifies each plugin by default, so you can count distinct third-party plugins.

### Query the Analytics API

On the Enterprise plan, the Analytics API answers "which plugins does my organization install and invoke" from Anthropic's records, with no exporter needed. [`GET /v1/organizations/analytics/plugins`](https://platform.claude.com/docs/en/api/admin/analytics/plugins/list) returns per-plugin, per-day install and invocation counts across Claude Code and Cowork, which you can group by user, RBAC group, or product.

Plugin activity that reaches Anthropic without a plugin name appears in one aggregate `third-party` row. [Find plugins in telemetry](/docs/en/plugins/security#find-plugins-in-telemetry) says which plugins Claude Code reports by name.

Authenticate the request with an API key that has the `read:analytics` scope, which a Primary Owner creates as described under [Access data programmatically](/docs/en/analytics#access-data-programmatically).

See the [endpoint reference](https://platform.claude.com/docs/en/api/admin/analytics/plugins/list) for the parameters and response fields.

## Next steps

* [Test plugins with evals](/docs/en/plugin-evals): measure how reliably the plugin steers Claude, not only what it costs
* [Lower the always-on figure](#lower-the-always-on-figure): what to change in the plugin to reduce its per-turn cost
* [Plugin security and trust](/docs/en/plugins/security#find-plugins-in-telemetry): which telemetry fields carry plugin names and when they're redacted
* [Monitoring usage](/docs/en/monitoring-usage): the full OpenTelemetry event reference