# Manage Claude Code plugins for your organization
Source: https://code.claude.com/docs/en/plugins/org

Control which plugins Claude Code installs and allows across your organization through managed settings.

[Managed settings](/docs/en/managed-settings) let you decide which plugins Claude Code installs and allows on every machine in your organization. Most controls on this page take effect only from managed settings.

This page is for administrators, and the settings here govern Claude Code.

> [!NOTE]
>
> These cases are covered on other pages:
>
> * **Installing plugins for yourself**: start at [Install plugins](/docs/en/plugins/install)
> * **Controlling which plugins members can use in claude.ai and Cowork**: see [Manage plugins for your organization](https://claude.com/docs/plugins/admin) on claude.com
> * **Rolling one plugin out to claude.ai, Cowork, and Claude Code together**: see [Choose a rollout route](https://claude.com/docs/plugins/org-rollout#choose-a-rollout-route) on claude.com
> * **The plugins page in claude.ai's admin settings**: you turn plugins on for members' claude.ai accounts on the [plugins page in **Organization settings**](https://claude.ai/admin-settings/skills?tab=inventory). Those plugins reach Claude Code as [synced plugins](/docs/en/plugins/loading#synced-plugins)

To review the policy keys in one place, see the [control matrix](#control-matrix).

## Pre-install and require plugins

A marketplace is a catalog of plugins that Claude Code fetches from a git repository, a URL, or a local path. Once you register a marketplace on a machine, Claude Code can install plugins from it.

To install plugins for a fleet, set two keys together in [managed settings](/docs/en/managed-settings), the policy file or server-delivered policy that every machine in your organization reads: `extraKnownMarketplaces` registers a marketplace on each machine, and `enabledPlugins` names the plugins to install and enable from it. [Choose a delivery mechanism](#choose-a-delivery-mechanism) covers how managed settings reach each machine.

### Choose a delivery mechanism

Managed settings reach a machine through one of three delivery mechanisms:

* **Server-managed settings**: set the plugin keys as JSON at [**Organization settings > Claude Code > Managed settings**](https://claude.ai/admin-settings/claude-code). Requires an [Owner role](/docs/en/server-managed-settings#access-control) in your Claude organization.
* **MDM policies**: on macOS, deliver a plist whose top-level keys are the settings keys. On Windows, store the whole JSON document as a string in a registry value. The plist domain and the registry key are in [Where each mechanism stores the policy](/docs/en/managed-settings#where-each-mechanism-stores-the-policy).
* **Managed settings file**: place a `managed-settings.json` at the platform's system path. You can also add files to the `managed-settings.d/` drop-in directory beside it. The file paths per platform are in [Where each mechanism stores the policy](/docs/en/managed-settings#where-each-mechanism-stores-the-policy), and the drop-in merge rules are in [Split a file-based policy across teams](/docs/en/managed-settings#split-a-file-based-policy-across-teams).

Use server-managed settings if you have a Claude for Teams or Enterprise organization on claude.ai and your devices aren't all under MDM. Otherwise use an MDM policy or the managed settings file. For the trade-off, see [Choose between server-managed and endpoint-managed settings](/docs/en/server-managed-settings#choose-between-server-managed-and-endpoint-managed-settings).

#### Which managed source applies on a machine

By default, Claude Code reads most keys from one managed settings source and [selects it by rank](/docs/en/managed-settings#how-claude-code-combines-managed-sources): server-managed settings first, then MDM policies, then the managed settings file. Set the plugin keys in every source you deploy, because a session can [run without your server-managed settings](/docs/en/server-managed-settings#platform-availability).

### Require a marketplace and its plugins

Add the marketplace under `extraKnownMarketplaces`, keyed by the marketplace's own `name` from its `marketplace.json`. Then add each plugin under `enabledPlugins` as `plugin-name@marketplace-name`. Each marketplace entry carries a `source` object with a `source` field naming the type, such as `github`. This managed settings example registers an organization marketplace and force-enables two plugins from it:

```json theme={null}
{
  "extraKnownMarketplaces": {
    "your-marketplace": {
      "source": { "source": "github", "repo": "your-org/your-marketplace" },
      "autoUpdate": true
    }
  },
  "enabledPlugins": {
    "code-formatter@your-marketplace": true,
    "deploy-helper@your-marketplace": true
  }
}
```

After the settings reach a machine, Claude Code registers the marketplace and installs the two plugins no later than the user's next session. Users see them in `/plugin`, and disabling one at their own scope doesn't stop it from loading, because managed settings take precedence over every other scope.

To block a plugin at every scope and hide it from the marketplace listing, set it to `false` in the managed `enabledPlugins` instead.

Adjust the `autoUpdate` and `source` fields for your marketplace:

* **`autoUpdate`**: `true` keeps the marketplace and its plugins refreshing in the background, and `false` turns that off. See [Set update policy](#set-update-policy).
* **`source`**: `github` is one of several source types. A `git` source takes a `url` for GitLab or an internal host, and a `url` source takes the address of a hosted `marketplace.json`. Every source shape is in the [marketplace reference](/docs/en/plugins/marketplace-reference).

If the marketplace is a private git repository, each user needs read access to it. The clone of a git-based marketplace runs with git on the user's machine, using stored credentials and no prompts. For users without git-host accounts, use a [seed](#seed-containers-and-ci) instead.

A managed entry also overrides a same-name marketplace entry or `--plugin-dir` copy from another source:

* **Marketplaces**: a managed marketplace entry replaces a lower-precedence entry with the same name, and the two entries' fields don't merge.
* **`--plugin-dir` copies**: `--plugin-dir` loads a plugin from a local directory for one session. For what happens when that copy's name matches a plugin your managed `enabledPlugins` names, see [Name conflicts](/docs/en/plugins/loading#name-conflicts).

Anthropic's official marketplace `claude-plugins-official` needs no `extraKnownMarketplaces` entry when `enabledPlugins` sets one of its plugins to `true`. That `name@claude-plugins-official` entry declares the marketplace by itself, wherever these keys apply. If you enable none of its plugins and still want it registered on every machine, give it an explicit entry, as [Allow the official marketplace and your own](#allow-the-official-marketplace-and-your-own) does.

### Require plugins per repository

To cover one repository's contributors instead of your whole fleet, set `extraKnownMarketplaces` and `enabledPlugins` in that repository's `.claude/settings.json`. The `extraKnownMarketplaces` entries apply only in a folder the contributor has trusted, and in an untrusted folder Claude Code ignores them without a message:

* **Interactive sessions**: Claude Code registers the marketplace only after the contributor accepts the [workspace trust dialog](/docs/en/permissions#what-runs-before-you-trust-a-folder) for that folder.
* **[Non-interactive `-p` runs](/docs/en/headless)**: the entries apply only in a folder whose trust the user already accepted interactively, or whose `hasTrustDialogAccepted` flag you set in `~/.claude.json`.

Setting `enabledPlugins` in the repository doesn't install the plugin. Once the marketplace is registered, ask each contributor to run `claude plugin install <name>@<marketplace> --scope project`. Until they do, the `/plugin` **Errors** tab can show a line ending in [`isn't installed here`](/docs/en/plugins/troubleshooting#plugin-is-enabled-in-project-settings-but-isnt-installed-here). Contributors don't need the install when a local `directory` or `file` marketplace lists the plugin with a [relative-path `source`](/docs/en/plugins/marketplace-reference#plugin-sources).

If you use a local `directory` or `file` source with a relative path, the path resolves against your repository's main checkout. When you run Claude Code from a git worktree, the path still points at the main checkout, so all worktrees share the same marketplace location.

To roll out a bundle of plugins with dependencies, put the bundle plugin in `enabledPlugins`, as [Plugin dependencies](/docs/en/plugins/dependencies) describes.

### When each surface applies the plugin keys

The table shows when each kind of Claude Code session applies `extraKnownMarketplaces` and `enabledPlugins`, from managed settings and from a repository's `.claude/settings.json`. For the Desktop app and the IDE extensions, see [Install a plugin](/docs/en/plugins/install#install-a-plugin).

| Surface | Managed `extraKnownMarketplaces` and `enabledPlugins` | Repository `.claude/settings.json` |
| :- | :- | :- |
| Terminal, interactive | Applied at session start on every machine that receives the settings | `extraKnownMarketplaces` applied after trust; `enabledPlugins` applied at session start |
| `-p` and CI | Applied at session start, with installs running in the background | `extraKnownMarketplaces` in trusted folders only; `enabledPlugins` applied |
| Cloud sessions | In an Anthropic-hosted environment, only server-managed settings reach the session, which waits for them before it installs plugins. MDM policies and managed settings files stay on the user's machine. For a self-hosted environment, see [Where and when a policy applies](/docs/en/managed-settings#where-and-when-a-policy-applies) | See [What carries over from your setup](/docs/en/cloud-environments#what-carries-over-from-your-setup) |

In a `-p` or CI run, marketplaces and plugins install in the background, so a plugin can be missing from the first turn. Set `CLAUDE_CODE_SYNC_PLUGIN_INSTALL=1` to make the run wait for the install before its first query.

### Confirm the rollout

Check that the marketplace and plugins arrived on a machine or in a CI run:

* **On one machine**: start Claude Code and run `/plugin`. The marketplace and the plugins are listed.
* **In CI**: run `claude -p` with `--output-format stream-json --verbose`. The `init` event lists the loaded plugins under `plugins`.

## Seed containers and CI

For container images and CI runners that can't clone at runtime, pre-populate a plugins directory at build time and point `CLAUDE_CODE_PLUGIN_SEED_DIR` at it. Claude Code registers the seed's marketplaces at startup and loads plugin caches from the seed in place, without cloning.

A seed also serves users who have no git-host account.

> [!NOTE]
>
> In CI/CD environments, configure a git credential helper before installing plugins from private repositories. On GitHub Actions, export a token with read access to the marketplace repository as `GH_TOKEN`, then run `gh auth setup-git`. The default workflow token can only access the workflow's own repository, so a private marketplace in another repository needs a personal access token or app token.

**1. Install into the seed at build time**

Set `CLAUDE_CODE_PLUGIN_CACHE_DIR` to the seed path so the marketplace and plugins install there instead of `~/.claude/plugins`:

```bash theme={null}
CLAUDE_CODE_PLUGIN_CACHE_DIR=/opt/claude-seed claude plugin marketplace add your-org/your-marketplace
CLAUDE_CODE_PLUGIN_CACHE_DIR=/opt/claude-seed claude plugin install code-formatter@your-marketplace
```

The seed has the same layout as `~/.claude/plugins`: `known_marketplaces.json`, `marketplaces/<name>/`, and `cache/<marketplace>/<plugin>/<version>/`. You can mount the seed at a different path than you built it at.

**2. Point the runtime at the seed**

Set `CLAUDE_CODE_PLUGIN_SEED_DIR=/opt/claude-seed` in the container's environment. To use several seeds, separate their paths with `:` on Unix or `;` on Windows. Claude Code uses the first seed that contains a given marketplace or plugin cache.

**3. Enable the plugins**

The plugins in a seed aren't enabled on their own. Set `enabledPlugins` for each seed plugin you want loaded, in managed settings or in the repository's `.claude/settings.json`.

To verify a seed, run `claude -p` with `--output-format stream-json --verbose` in the image. In the `init` event's `plugins` list, each loaded plugin's `path` is under the seed, such as `/opt/claude-seed/cache/your-marketplace/code-formatter/1.0.0`.

Seed marketplaces follow these rules:

* **Read-only**: Claude Code never writes to the seed and forces `autoUpdate` off for seed marketplaces.
* **Build from the declared source**: if user or managed settings declare a seed marketplace's name in `extraKnownMarketplaces`, build the seed from that source and `ref`.
* **Opting out**: when the repository's settings enable a seed plugin, users opt out with `claude plugin disable`, not by removing the marketplace.
* **Update and remove fail**: `claude plugin marketplace update <name>` and `remove` without `--scope` on a seed marketplace fail with a message that names the seed directory.
* **Policy still applies**: the [allowlist and blocklist](#restrict-what-users-can-install) check a seed marketplace's recorded source too. Allow the source you built the seed from.

For fleets with no outbound git access, combine a seed with `directory` or `file` marketplace sources on a shared mount. Set `CLAUDE_CODE_DISABLE_NONESSENTIAL_TRAFFIC=1` as well, which also turns off [plugin auto-update](/docs/en/plugins/loading#when-auto-update-runs). If a proxy is available, see [Proxy configuration](/docs/en/network-config#proxy-configuration) for the variables to set.

## Restrict what users can install

The managed `strictKnownMarketplaces` allowlist and `blockedMarketplaces` blocklist decide which marketplace sources plugins may come from. A marketplace's source is the git repository, URL, or local path that Claude Code fetches it from. Both lists match the source of the marketplace a plugin comes from, not the plugin's own entry inside that marketplace.

For the common lockdown, which allows the official marketplace and your own, see [Allow the official marketplace and your own](#allow-the-official-marketplace-and-your-own). Pair it with [`disableSideloadFlags`](#control-matrix) so users can't load plugins from a local directory or URL either.

Both lists apply before anything downloads and again at session start:

* **Before a download**: the lists apply when a user adds a marketplace and on every install, update, refresh, and auto-update.
* **At session start**: Claude Code checks installed marketplace plugins again. When a list stops one from loading, `/plugin` shows an error such as one of these:
  * `Marketplace "<name>" is not in the allowed marketplace list`
  * `Marketplace "<name>" is blocked by enterprise policy`

Where the two lists are enforced depends on where you set them:

* **The claude.ai admin console**: Claude Code enforces both lists in the sessions that [read server-managed settings](/docs/en/managed-settings#where-and-when-a-policy-applies). claude.ai checks them when anyone in your organization adds a marketplace from a git repository on claude.ai, or from the Desktop app's **Customize** or **Plugins** page outside the Code tab.

  That covers a marketplace a member adds for their own account and one added for the whole organization. claude.ai refuses a repository that the allowlist doesn't allow or that the blocklist names. It doesn't re-check a marketplace that was added in either place before you set the lists, and it doesn't check uploaded plugins.

  If you [give groups different settings](/docs/en/server-managed-settings#give-groups-different-settings), claude.ai checks a marketplace added for the whole organization against the allowlist in the catch-all configuration, **Everyone else**.
* **A managed settings file, OS-level policy, or other managed source**: Claude Code enforces both lists where it reads that source. claude.ai doesn't read it.

While any allowlist is set, or a blocklist names any source other than [`skills-dir`](#blocklist-with-blockedmarketplaces), a plugin whose marketplace Claude Code can't find doesn't load. `/plugin` shows the policy error for it rather than a not-found error. The common case is a stale `enabledPlugins` entry for a marketplace nobody registered.

### Control matrix

The table lists each plugin policy key, what it enforces, and what it can't do.

| Key | What it enforces | What it can't do |
| :- | :- | :- |
| `strictKnownMarketplaces` | Allowlist of marketplace sources. `[]` blocks every source, including the official marketplace. Alias: `allowedMarketplaces` | Doesn't register a marketplace, restrict entries inside an allowed marketplace, or block `--plugin-dir` |
| `blockedMarketplaces` | Blocklist of marketplace sources, checked before the allowlist | Doesn't block a marketplace already registered from a source it doesn't match |
| `syncClaudeAiPlugins` | Set `false` to stop terminal sessions downloading and loading the plugins [synced from claude.ai](/docs/en/plugins/loading#synced-plugins) for each user's account. Requires Claude Code v2.1.273 or later | Doesn't turn off one synced plugin. For that, set `"<name>@synced": false` in [`enabledPlugins`](/docs/en/settings-reference#enabledplugins) |
| `enabledPlugins` | `true` force-enables, `false` blocks at every scope and hides the plugin | Doesn't install a plugin whose marketplace isn't registered or allowed |
| `disableSideloadFlags` | Rejects `--plugin-dir`, `--plugin-url`, `--agents`, the Agent SDK `plugins` option, and folders named in the [`CLAUDE_CODE_PLUGIN_DIRS`](/docs/en/env-vars#variables) variable at startup. Rejects `--mcp-config` too, unless every MCP server in it is an [in-process `type: "sdk"` entry](/docs/en/agent-sdk/mcp#sdk-mcp-servers). Still accepts a `--mcp-config` server whose name you list in the [`allowedMcpConfigFlagServers`](/docs/en/settings-reference#allowedmcpconfigflagservers) setting. A session with that server runs without `--plugin-dir` plugins. Refuses plugin folders an Agent SDK application adds mid-session with the [`addPlugins`](/docs/en/agent-sdk/typescript#load-more-plugin-folders-with-addplugins) option | Doesn't restrict `.mcp.json`, `claude mcp add`, or servers a local Agent SDK application adds with the [`setMcpServers()`](/docs/en/agent-sdk/typescript#mcpsetserversresult) method. Pair it with the [`allowedMcpServers`](/docs/en/managed-mcp) setting |
| `disableCommandPluginSources` | Blocks plugins with a [`command` source](/docs/en/plugins/marketplace-reference#command-plugin-source), which install by running a command on the user's machine. They can't install or update, and they stop loading in terminal sessions. See the [setting's entry](/docs/en/settings-reference#disablecommandpluginsources) for its default and the `headersHelper` commands it also blocks | Doesn't block other source types |
| `allowManagedHooksOnly` | Restricts which hooks run. See [`allowManagedHooksOnly`](/docs/en/settings-reference#allowmanagedhooksonly) | Doesn't trust hooks from plugins users enable themselves |
| [`allowManagedPermissionRulesOnly`](/docs/en/settings-reference#allowmanagedpermissionrulesonly) | Ignores the `allowed-tools` field in a plugin's skills and commands, apart from [exempt sources](#exempt-plugins-from-managed-only-rules) | Doesn't stop a plugin from loading |
| `strictPluginOnlyCustomization` | Blocks skills, agents, hooks, and MCP servers from user and project sources. It also stops [skills-directory plugins](#keep-skills-directory-plugins-loading) loading. Set `true` to cover all four types, or an array of `skills`, `agents`, `hooks`, and `mcp` values such as `["skills", "hooks"]` to cover some | Doesn't restrict which plugins users install, or reject the CLI flags that sideload plugins, agents, and MCP servers. Pair it with `strictKnownMarketplaces` and `disableSideloadFlags` |
| `pluginSuggestionMarketplaces` | Marketplaces whose plugins may appear as install suggestions in the terminal. See [Recommend plugins](#recommend-plugins) | Doesn't affect the built-in tips |
| `pluginTrustMessage` | Appends your text to the [trust warning](/docs/en/plugins/security#trust-warning-before-you-install) in the `/plugin` details pane. On v2.1.339 or later, users who [type `/plugin install`](/docs/en/plugins/install#install-a-plugin) with `name@marketplace` or a [git address](/docs/en/plugins/install#install-from-a-git-address) see your text after the install | Doesn't change the warning's text |
| `allowedChannelPlugins` | Replaces the default list of plugins allowed to push channel messages. Requires `channelsEnabled: true` | See [Restrict which channel plugins can run](/docs/en/channels#restrict-which-channel-plugins-can-run) |
| [`CLAUDE_CODE_DISABLE_OFFICIAL_MARKETPLACE_AUTOINSTALL=1`](/docs/en/env-vars) | Stops interactive terminal sessions from auto-registering the official marketplace | Doesn't remove a marketplace already registered. The allowlist and blocklist gate the same auto-registration without it. A machine that started once with it set doesn't resume auto-registration after you unset it |
| [`allowManagedModsOnly`](/docs/en/plugins/mods/admin#stop-user-installed-mods-from-loading) | Stops every installed [mod](/docs/en/plugins/mods/overview) that doesn't [count as your organization's](/docs/en/plugins/mods/admin#install-your-organizations-mods) from running its hooks | Doesn't stop a plugin that contains a mod from installing. For that, use the marketplace keys in this table |

Every key in the table is a managed setting, apart from these:

* **`enabledPlugins`**: you can set it in any scope, and managed settings lock it.
* **`syncClaudeAiPlugins`**: each user can also set it in their own user or local settings. See its [scope in the settings reference](/docs/en/settings-reference#syncclaudeaiplugins).
* **`CLAUDE_CODE_DISABLE_OFFICIAL_MARKETPLACE_AUTOINSTALL`**: this is an environment variable that you deliver through the managed `env` block shown under [Turn updates off for the whole fleet](#turn-updates-off-for-the-whole-fleet).
* **`allowManagedModsOnly`**: this is an option on a built-in plugin, which you set under `pluginConfigs` in managed settings. See [Stop user-installed mods from loading](/docs/en/plugins/mods/admin#stop-user-installed-mods-from-loading).

Each settings key here has an entry in the [settings reference](/docs/en/settings-reference).

#### Aliases for the marketplace keys

`strictKnownMarketplaces` can also be spelled `allowedMarketplaces`, and `extraKnownMarketplaces` can also be spelled `additionalMarketplaces`.

* **Version**: the aliases require Claude Code v2.1.232 or later, and older clients ignore them. In a file that a mixed fleet reads, keep the canonical names.
* **Both spellings set**: when a file sets both spellings, the canonical key's value applies.

### Allowlist with `strictKnownMarketplaces`

Set the allowlist to a list of these source objects. Most entries match exactly, `hostPattern` and `pathPattern` entries match as regular expressions, and `github` owner wildcards match by owner:

* **`github`**: `{ "source": "github", "repo": "your-org/approved-plugins" }`, with optional `ref` and `path`.
* **`github` owner wildcard**: `{ "source": "github", "repo": "your-org/*" }` matches every repository under that owner. The `*` must stand for the whole repository name. Claude Code ignores entries such as `*/plugins` and `your-org/tools-*` as invalid, so they match nothing. Requires Claude Code v2.1.223 or later.
* **`git`**: `{ "source": "git", "url": "https://gitlab.example.com/tools/plugins.git" }`, with optional `ref` and `path`.
* **`url`**: `{ "source": "url", "url": "https://plugins.example.com/marketplace.json" }`.
* **`file` and `directory`**: `{ "source": "file", "path": "/opt/marketplace/marketplace.json" }` or `{ "source": "directory", "path": "/opt/marketplace/plugins" }`, with absolute paths.
* **`hostPattern`**: `{ "source": "hostPattern", "hostPattern": "^github\\.example\\.com$" }`, matched against the host of `github`, `git`, and `url` sources. The pattern matches anywhere in the hostname, so anchor it with `^` and `$` as shown to match the whole host. A `github` source always counts as `github.com`. Use a `hostPattern` entry for a GitHub Enterprise Server or GitLab host where developers create their own marketplaces. The [GHES page](/docs/en/github-enterprise-server#allowlist-ghes-marketplaces-in-managed-settings) has the worked example.
* **`pathPattern`**: `{ "source": "pathPattern", "pathPattern": "^/opt/approved/" }`, matched against the `path` of `file` and `directory` sources. The pattern matches anywhere in the path, so start it with `^` to pin a directory prefix.
* **`skills-dir`**: `{ "source": "skills-dir" }` matches no marketplace. For what it does, see [Keep skills-directory plugins loading](#keep-skills-directory-plugins-loading).

#### How entries match

A `url` entry matches on its `url` value; `headers` aren't compared. For `github` and `git` entries, the `repo` or `url`, the `ref`, and the `path` must all match, or be absent on both sides:

* An entry without `ref` doesn't cover a source with `ref: "main"`.
* An entry for `your-org/your-marketplace` doesn't cover a `git` URL that clones the same repository.
* A trailing slash, a `.git` suffix, or `ssh://` in place of `https://` is a different value.

If developers add a marketplace from more than one source, add an entry for each source.

Owner-wildcard entries follow the exact rules for `ref` and match any `path` inside the repository unless the entry pins one. Wildcard matching is case-sensitive on the allowlist.

#### Keep skills-directory plugins loading

Skills-directory plugins are the plugins users keep under `~/.claude/skills/` or a project's `.claude/skills/` in folders that carry a `.claude-plugin/plugin.json`. If you set any allowlist without a `{ "source": "skills-dir" }` entry, they stop loading. If you lock any customization type with [`strictPluginOnlyCustomization`](/docs/en/settings-reference#strictpluginonlycustomization), they stop loading whether or not the entry is present. The allowlist doesn't apply to plain [skills](/docs/en/skills), meaning a `SKILL.md` without that manifest.

#### Marketplaces hosted on claude.ai

The allowlist and blocklist match a [marketplace hosted on claude.ai](/docs/en/plugins/install#add-from-claude-ai) by its host. To allow or block one, add a `hostPattern` entry that matches `claude.ai` to `strictKnownMarketplaces` or `blockedMarketplaces`. On the allowlist, such an entry admits your organization's claude.ai marketplaces and the claude.ai default marketplaces, but not a marketplace made of a member's own claude.ai uploads or one whose scope claude.ai didn't state. Requires Claude Code v2.1.273 or later.

#### Lock every source out

An empty allowlist, `[]`, locks every marketplace source out, including the official marketplace.

This lockdown doesn't cover the plugins [synced from claude.ai](/docs/en/plugins/loading#synced-plugins), which Claude Code downloads from each user's account rather than from a marketplace. To stop those as well, turn off the **Plugins and skills** setting on claude.ai for your organization. To stop them in terminal sessions and keep that setting on, set [`syncClaudeAiPlugins`](/docs/en/settings-reference#syncclaudeaiplugins) to `false` in managed settings.

### Blocklist with `blockedMarketplaces`

`blockedMarketplaces` takes the same source objects as [`strictKnownMarketplaces`](#allowlist-with-strictknownmarketplaces) and is checked first, so a source on both lists is blocked. Blocklist matching is wider than allowlist matching:

* The `git@` and `https://` forms, `.git` suffixes, and trailing slashes of one `github.com` repository all match the same entry.
* A `github` entry also blocks the equivalent `git` URL, and the other way around.
* For an `owner/*` entry, the owner comparison is case-insensitive.
* An entry without `ref` or `path` blocks every ref and path of the repositories it matches.

This entry blocks every marketplace repository under one GitHub owner:

```json theme={null}
{
  "blockedMarketplaces": [
    { "source": "github", "repo": "untrusted-org/*" }
  ]
}
```

The `url` entries in `blockedMarketplaces` also apply when a user adds an `https://` repository URL that Claude Code [clones rather than fetches](/docs/en/plugins/cli-reference#plugin-marketplace-add), such as a bare `github.com` or `gitlab.com` repository URL. The user can't add that URL if an entry names it. The match ignores the `.git` suffix and any ref the user appends after `#`. Requires Claude Code v2.1.232 or later.

A `{ "source": "skills-dir" }` entry here stops [skills-directory plugins](#keep-skills-directory-plugins-loading) from loading, from both `~/.claude/skills/` and a project's `.claude/skills/`.

### Allow the official marketplace and your own

Most organizations allow the official marketplace and their own, and register both so every machine has them. This managed settings policy allows both marketplaces, registers both, force-enables two plugins, and rejects `--plugin-dir`:

```json theme={null}
{
  "strictKnownMarketplaces": [
    { "source": "github", "repo": "anthropics/claude-plugins-official" },
    { "source": "github", "repo": "your-org/*" },
    { "source": "skills-dir" }
  ],
  "extraKnownMarketplaces": {
    "claude-plugins-official": {
      "source": { "source": "github", "repo": "anthropics/claude-plugins-official" }
    },
    "your-marketplace": {
      "source": { "source": "github", "repo": "your-org/your-marketplace" },
      "autoUpdate": true
    }
  },
  "enabledPlugins": {
    "code-formatter@your-marketplace": true,
    "deploy-helper@your-marketplace": true
  },
  "disableSideloadFlags": true
}
```

On a machine with this policy, adding any source outside the list, for example `/plugin marketplace add https://example.com/other-marketplace.git`, fails with a message containing `is blocked by enterprise policy` followed by the allowed sources. `claude --plugin-dir ./x` exits with a message naming `disableSideloadFlags`.

If you remove the `{ "source": "skills-dir" }` entry from this allowlist, [skills-directory plugins](#keep-skills-directory-plugins-loading) stop loading.

Register both marketplaces with explicit `extraKnownMarketplaces` entries, as this policy does, rather than relying on the allowlist or on the official marketplace registering itself:

* **The allowlist doesn't register anything**: an `extraKnownMarketplaces` entry does, and it must itself pass the allowlist. Claude Code refuses to register a managed marketplace whose source the allowlist doesn't match.
* **The official marketplace registers itself only in an interactive terminal session**: even there, it registers only when the allowlist permits it. A `-p` run or a terminal attached to a cloud session never registers it.
* **A blocked attempt is remembered**: if a machine ever ran under a policy that blocked the official marketplace, Claude Code records the blocked attempt and doesn't retry after the policy changes. An `[]` lockdown is one such policy. That machine registers it again only through an `extraKnownMarketplaces` entry such as the one in this policy, an `enabledPlugins` entry for one of its plugins, or a manual `/plugin marketplace add`.

## Exempt plugin `allowed-tools` frontmatter from managed-only rules

If you turn on the [`allowManagedPermissionRulesOnly`](/docs/en/settings-reference#allowmanagedpermissionrulesonly) setting, developers can get permission prompts for tools that a plugin's skills and commands pre-approve in their [`allowed-tools`](/docs/en/skills#pre-approve-tools-for-a-skill) field. To exempt that field in your own marketplace's plugins, declare that marketplace in the managed `extraKnownMarketplaces` setting, as [Allow the official marketplace and your own](#allow-the-official-marketplace-and-your-own) shows.

In Claude Code v2.1.284 or later, the `allowManagedPermissionRulesOnly` setting applies to that field in plugins from every source except these:

* **Marketplaces in your managed settings**: declared in `extraKnownMarketplaces`, or matched by a [`strictKnownMarketplaces`](#allowlist-with-strictknownmarketplaces) entry other than a `hostPattern` or `pathPattern` entry. Entries an embedding host supplies as [parent settings](/docs/en/managed-settings#let-an-embedding-host-add-policy) don't count
* **Your organization's [claude.ai marketplaces](/docs/en/plugins/install#add-from-claude-ai)**: one your organization added, or a default marketplace that claude.ai hosts itself. It counts when the developer is signed in to that organization, with or without an `extraKnownMarketplaces` entry. A marketplace of a member's own uploads doesn't count
* **Anthropic**: built-in plugins, and an [official marketplace](/docs/en/plugins/security#official-marketplace-names) registered from Anthropic's GitHub organization with no `ref` or `path` field. In cloud sessions, [synced plugins](/docs/en/plugins/loading#synced-plugins) that claude.ai marks as official count too
* **Session-only plugins**: for example, one loaded with the `--plugin-dir` flag, apart from the [Claude Desktop and `anthropic-skills` cases](/docs/en/settings-reference#allowmanagedpermissionrulesonly). To block that flag, turn on the [`disableSideloadFlags`](#control-matrix) setting

If `/status` [lists a skill from your marketplace as ignored](/docs/en/skills#when-only-managed-permission-rules-apply), check that the marketplace's entry meets the conditions for its type, for example:

* **A `github` entry in `strictKnownMarketplaces`**: check that its `path` field matches the path the marketplace was added with, or that both omit it
* **A marketplace you define inline with the `settings` source**: omit [`command`](/docs/en/plugins/marketplace-reference#command-plugin-source) plugin entries. Give each [`npm` plugin entry](/docs/en/plugins/marketplace-reference#npm-plugin-source) a `registry` field and a bare `package` name such as `@example/formatter`, with no version, URL, or `npm:` alias in it

## Set update policy

You can set update policy per marketplace, for the whole fleet, or per user group through release channels.

### Turn auto-update on or off per marketplace

Plugin auto-update runs in the background after startup for marketplaces that have it turned on. For which marketplaces have it on by default, see [When auto-update runs](/docs/en/plugins/loading#when-auto-update-runs). To decide for the fleet, set `"autoUpdate": true` or `false` on a managed `extraKnownMarketplaces` entry:

* If the managed entry sets the field, Claude Code refuses the user's `/plugin` toggle with an error that starts `Auto-update for '<name>' is set by`.
* If the managed entry leaves the field unset, the user's toggle persists.

### Turn updates off for the whole fleet

To turn plugin auto-update off for every marketplace, set `DISABLE_AUTOUPDATER` in the managed `env` block, as this example does. The same variable also stops Claude Code's own updates:

```json theme={null}
{
  "env": {
    "DISABLE_AUTOUPDATER": "1"
  }
}
```

To stop Claude Code's own updates but keep plugin auto-update, add `"FORCE_AUTOUPDATE_PLUGINS": "1"` to the same block. The other [environment variables that stop plugin auto-update](/docs/en/plugins/loading#when-auto-update-runs) work the same way.

`DISABLE_AUTOUPDATER` doesn't cover plugins with a [`command` source](/docs/en/plugins/marketplace-reference#command-plugin-source). Claude Code re-runs each enabled one's command every session and installs the output when it changed. For what stops those runs, see [When a command source re-runs](/docs/en/plugins/loading#when-a-command-source-re-runs).

### Assign release channels to user groups

To run stable and early-access channels, [host two marketplaces](/docs/en/plugins/host-marketplace#run-release-channels) that point at different refs of the same plugins. You can then give each user group its own marketplace in these ways:

* **Endpoint-managed settings**: deploy a separate [managed settings file or MDM profile](/docs/en/managed-settings#delivery-mechanisms) to each group's devices. If a device also has an organization-wide source, check [which source applies](/docs/en/managed-settings#precedence-within-the-managed-tier).
* **Claude apps gateway**: define one [gateway policy](/docs/en/claude-apps-gateway-config#managed) per group. By default, the gateway applies the first policy that matches a user, so order the policies so that each user matches their group's policy first. List every marketplace a group needs in its `extraKnownMarketplaces` map, because policies' maps don't merge.
* **Server-managed settings**: on an Enterprise plan, [give each group its own configuration](/docs/en/server-managed-settings#give-groups-different-settings) in the admin console. That configuration doesn't merge with the organization-wide one, so include every setting and marketplace the group needs.

With any of these mechanisms, give the stable group this setting:

```json theme={null}
{
  "extraKnownMarketplaces": {
    "stable-tools": {
      "source": { "source": "github", "repo": "your-org/stable-tools" },
      "autoUpdate": true
    }
  }
}
```

Give the early-access group the same setting for the second marketplace, `latest-tools`.

## Recommend plugins

Marketplace owners can attach `relevance` signals to entries so Claude Code suggests the plugin when a project matches.

Suggestions from a marketplace appear only when it's registered on the user's machine, you list its name in `pluginSuggestionMarketplaces` in managed settings, and you declare its source in the same policy. Declare the source either as the marketplace's `extraKnownMarketplaces` entry or as an allowlist entry. The official marketplace needs only the name. See [Enable suggestions in managed settings](/docs/en/plugins/relevance#enable-suggestions-in-managed-settings).

> [!NOTE]
>
> In a cloud session's conversation or the desktop app's Code tab, Claude can suggest plugins whether or not you set `pluginSuggestionMarketplaces`. To turn those suggestions off, see [Turn off plugin suggestions](/docs/en/claude-code-on-the-web#turn-off-plugin-suggestions).

## Audit and review

OpenTelemetry events and the Analytics API tell you what your fleet installs and runs.

For what a plugin can run on a machine and what each trust tier permits, read [Plugin security](/docs/en/plugins/security) before you approve a marketplace.

### OpenTelemetry events

The `claude_code.plugin_installed` event records installs such as those from the `/plugin` command. The `claude_code.plugin_loaded` event records each enabled plugin at session start. Both events redact or omit third-party plugin and marketplace names unless you set `OTEL_LOG_TOOL_DETAILS=1`, as [Redacted plugin names in your backend](/docs/en/plugins/measure#redacted-plugin-names-in-your-backend) shows. Field lists are under [Plugin installed event](/docs/en/monitoring-usage#plugin-installed-event) and [Plugin loaded event](/docs/en/monitoring-usage#plugin-loaded-event).

### Analytics API

On the Enterprise plan, `GET /v1/organizations/analytics/plugins` returns per-plugin, per-day install and invocation counts across Claude Code and Cowork. You can group the counts by user or RBAC group. Plugin activity that reaches Anthropic without a plugin name appears in one aggregate `third-party` row. See the [endpoint reference](https://platform.claude.com/docs/en/api/admin/analytics/plugins/list) and [Access data programmatically](/docs/en/analytics#access-data-programmatically) for the key it needs.

## Plan for what managed settings can't enforce

These requests from security reviews have no dedicated key in the current settings schema. The nearest existing controls are:

* **Per-user or per-group targeting**: deliver each group its own settings, as under [Assign release channels to user groups](#assign-release-channels-to-user-groups)
* **Restricting entries inside an allowed marketplace**: the allowlist matches marketplace sources. To block one plugin from an allowed marketplace, set it to `false` in managed `enabledPlugins`.
* **Hiding `/plugin`**: no key disables the command. The nearest equivalent combines an allowlist naming only your marketplace, managed `enabledPlugins` entries for the plugins you supply, and `disableSideloadFlags`.
* **Gating `--plugin-dir` through the allowlist**: the allowlist doesn't cover `--plugin-dir`. `disableSideloadFlags` does.
* **Enforcing the claude.ai plugin toggles through these keys**: you can't set these keys from the [plugins page in **Organization settings**](https://claude.ai/admin-settings/skills?tab=inventory). What members and your organization turn on in claude.ai reaches the CLI as [synced plugins](/docs/en/plugins/loading#synced-plugins), which have their own controls.

## Troubleshoot policy

If plugin policy doesn't behave as expected on a machine, check for these symptoms first:

* **The managed file didn't parse**: when a `managed-settings.json` isn't valid JSON, Claude Code refuses to start and prints [an error naming the file](/docs/en/errors#managed-settings-document-could-not-be-parsed). A file that parses but has one invalid entry keeps the rest of its policy. See [Invalid entries in managed settings](/docs/en/managed-settings#invalid-entries-in-managed-settings).
* **The managed source didn't load**: run `/status` inside Claude Code in a terminal and look for `Enterprise managed settings` in the list of setting sources. If it's missing, see [Read the source in /status](/docs/en/managed-settings#read-the-source-in-/status).
* **A user reports that a marketplace is `blocked by enterprise policy`**: to find the setting behind the message, see [Blocked by your organization](/docs/en/plugins/troubleshooting#blocked-by-your-organization)
* **A plugin the user disabled in `~/.claude/settings.json` still loads**: another settings source re-enabled it, such as a managed `enabledPlugins` entry that force-enables it. `/plugin` and `claude plugin list` show `Disabled in ~/.claude/settings.json but still loads` with that settings source.

## Next steps

* [Marketplace reference](/docs/en/plugins/marketplace-reference#marketplace-sources): the `source` values `extraKnownMarketplaces`, `strictKnownMarketplaces`, and `blockedMarketplaces` accept
* [Host and maintain a marketplace](/docs/en/plugins/host-marketplace): run the marketplace your policy points at
* [Plugin security and trust](/docs/en/plugins/security): what a plugin can do on a machine and how to review one before installing
* [Manage mods for your organization](/docs/en/plugins/mods/admin): turn off or limit mods, the plugins that run JavaScript inside Claude Code
* [Server-managed settings](/docs/en/server-managed-settings): deliver these keys from the claude.ai admin console
* [Troubleshoot plugins](/docs/en/plugins/troubleshooting#blocked-by-your-organization): the messages users see when policy blocks them