# Plugins overview
Source: https://code.claude.com/docs/en/plugins/overview

Understand what a Claude Code plugin is, when you need one instead of a standalone skill or MCP server, and which page to read to install or create one.

A Claude Code plugin is a directory of skills, agents, hooks, MCP servers, or other components that Claude Code installs and loads as one unit. Most plugins come from a marketplace, which is a catalog that lists plugins and where to fetch each one. You can also load a plugin from a folder someone gives you, or [build your own](/docs/en/plugins/create).

> [!NOTE]
>
> These cases are covered on other pages:
>
> * **You use claude.ai chat or Cowork and not Claude Code**: see [Plugins on claude.ai and in Cowork](https://claude.com/docs/plugins/overview)
> * **You built an MCP server and want it in Anthropic's directory**: see [Publish to the directory](https://claude.com/docs/directory/publish)
> * **You want Claude Code inside VS Code or a JetBrains IDE**: that's the VS Code extension or the JetBrains plugin, not a Claude Code plugin. See [Use Claude Code in VS Code](/docs/en/vs-code) or [JetBrains IDEs](/docs/en/jetbrains)

To try a plugin now, run `/plugin` in a Claude Code terminal session and install one from the **Discover** tab, which lists the plugins from your marketplaces. From there:

* [Install and manage plugins](/docs/en/plugins/install): the full install steps, scopes, and other surfaces
* [Create a plugin](/docs/en/plugins/create): build your own
* [Decide whether you need a plugin](#decide-whether-you-need-a-plugin): whether a plugin is the right tool for what you want

## Understand what a plugin is

A plugin is a directory of components, usually with a manifest. The manifest, a JSON file at `.claude-plugin/plugin.json`, gives the plugin its name and can add a version, a description, and other [metadata](/docs/en/plugins/manifest-reference). The components are what the plugin adds to Claude Code, such as:

* [**Skills**](/docs/en/plugins/components#skills): `SKILL.md` instructions Claude loads when relevant, and that you can also run as a command
* [**Agents**](/docs/en/plugins/components#agents): subagent definitions Claude can delegate to
* [**Hooks**](/docs/en/plugins/components#hooks): commands Claude Code runs at points in its lifecycle, such as after every edit
* [**A hooks module**](/docs/en/plugins/mods/overview): hooks written as JavaScript functions, which can also draw panes and add commands. A plugin that has one is called a mod. Some mods are [built into Claude Code](/docs/en/plugins/mods/overview#mods-built-into-claude-code).
* [**MCP servers**](/docs/en/plugins/components#mcp-servers): tool servers Claude Code connects to while the plugin is enabled

This diagram shows a plugin named `my-plugin` that holds a skill, an agent, hooks, and an MCP server, and what you get from each file once the plugin loads.

![Diagram in two columns joined by five straight arrows. Left, the directory of a plugin named my-plugin, holding a manifest at .claude-plugin/plugin.json, skills/review/SKILL.md, agents/reviewer.md, hooks/hooks.json, .mcp.json, and other components. Right, what each file gives you in your session: the manifest sets the plugin name, my-plugin; the skill runs as /my-plugin:review; the agent file is a subagent Claude can delegate to; the hooks file holds hooks that run on lifecycle events; and .mcp.json adds an MCP server that gives Claude tools.](https://mintcdn.com/claude-code/YB7cfQ3GGHWloF2k/images/plugin-directory.svg?fit=max\&auto=format\&n=YB7cfQ3GGHWloF2k\&q=85\&s=bc814b36681b2e30bd04f688add9b56a)

For component types a plugin can hold, with an example of each, see [Plugin components](/docs/en/plugins/components). To see where each piece is located in a plugin's directory, use the [plugin explorer](/docs/en/plugins/components#explore-the-plugin-directory) on that page.

### Decide whether you need a plugin

Skills, subagents, hooks, and MCP servers all work on their own, without a plugin. A skill you save in `~/.claude/skills/`, for example, is available in every project on your machine. To set one up on its own, see [Skills](/docs/en/skills), [Subagents](/docs/en/sub-agents), [Hooks](/docs/en/hooks-guide), or [MCP](/docs/en/mcp).

Use a plugin when you want several skills, subagents, hooks, or MCP servers packaged as one unit. Install one to get a setup someone else built, with one command and updates from its marketplace. Make one to share your own setup, install it in many projects, or publish versioned releases.

### What an enabled plugin adds to your sessions

An enabled plugin is part of every session, not only the sessions where you use it. That has a few consequences worth knowing before you install one:

* **Context and usage**: for each skill, agent, and command that [Claude can invoke on its own](/docs/en/skills#control-who-invokes-a-skill), the name and description are in Claude's context on every turn so that Claude knows it exists. Those tokens count toward your usage and leave less room in the [context window](/docs/en/context-window) even in sessions where nothing from the plugin runs. The full text of a skill or agent loads only when it's used. What the plugin's MCP servers add per turn follows [MCP tool search](/docs/en/mcp#scale-with-mcp-tool-search).
* **Processes**: MCP servers the plugin defines run alongside each session where it's enabled, and its hooks fire at their events.
* **Permissions**: what the plugin runs, it runs as you. See [Plugin security and trust](/docs/en/plugins/security) for what to review first.

You can check a plugin's footprint at each stage:

* **Before you install**: open the plugin from the **Marketplaces** tab in `/plugin`. Plugins in Anthropic's official marketplace show a **Context cost** estimate there.
* **After you install**: [Measure what a plugin costs](/docs/en/plugins/measure#measure-what-a-plugin-costs) shows how to read a plugin's footprint, and the **Installed** tab's **Not used recently** group lists plugins you could turn off.
* **To stop it without uninstalling**: disable the plugin with `/plugin` or, in your shell, `claude plugin disable`. See [Manage installed plugins](/docs/en/plugins/install#manage-installed-plugins).

## Get plugins from a marketplace

A marketplace is a repository or directory with a `.claude-plugin/marketplace.json` file that lists plugins and where to fetch each one. It's a catalog, not a hosted store. You add a marketplace once, then install plugins from it by name, such as `commit-commands@claude-plugins-official`.

> [!NOTE]
>
> A plugin marketplace isn't [Claude Marketplace](https://claude.com/marketplace). Claude Marketplace is the website at claude.com/marketplace where you browse plugins, connectors, partner products, and service partners. It isn't a marketplace you add with `/plugin marketplace add`.

Claude Code adds Anthropic's official marketplace the first time you start an interactive terminal session, unless a [managed policy](/docs/en/plugins/org#allow-the-official-marketplace-and-your-own) blocks it. For topic-specific and deprecated marketplaces, see [Anthropic's marketplaces](/docs/en/plugins/anthropic-marketplaces). To see what the official one lists, open the **Discover** tab of `/plugin` in a session or browse [Claude Marketplace](https://claude.com/marketplace/plugins).

This diagram shows the path from a marketplace to your session. A marketplace lists a plugin, you install that plugin, and Claude Code loads its components.

![Diagram of the marketplace path in three boxes, left to right. A marketplace, a catalog of plugins, lists a plugin. The plugin is one directory installed as a unit, holding skills, agents, hooks, MCP servers, and other components. You install the plugin into Claude Code, which loads its components.](https://mintcdn.com/claude-code/YB7cfQ3GGHWloF2k/images/plugins-model.svg?fit=max\&auto=format\&n=YB7cfQ3GGHWloF2k\&q=85\&s=252cfa8905b2de3328e46c8b99163e7d)

[Install and manage plugins](/docs/en/plugins/install#install-a-plugin) has the install steps for each place you run Claude Code. While you're developing a plugin, load it straight from its folder with `--plugin-dir`, as [Develop without a marketplace](/docs/en/plugins/create#develop-without-a-marketplace) shows.

### Make an installed plugin available in your session

Before a plugin you installed gives you a skill you can run, it has to be present at each of these layers:

* **Settings**: your settings list the marketplaces you've added and the plugins that are enabled.
* **Disk**: `~/.claude/plugins/` holds what Claude Code has fetched and installed.
* **Session**: plugins load at startup, or when you [reload plugins](/docs/en/plugins/loading#check-which-stage-a-plugin-reached).

Read [Plugin loading reference](/docs/en/plugins/loading) for the rules at each layer, including which settings file takes precedence and where the files are on disk.

## Tell Anthropic's marketplaces from third-party ones

A marketplace's name places it in one of three tiers. Claude Code accepts the official and community names for marketplaces sourced from `github.com/anthropics/` repositories:

* **Official**: marketplaces with one of Anthropic's [official marketplace names](/docs/en/plugins/security#official-marketplace-names), including `claude-plugins-official` and `claude-code-plugins`.
* **Community**: marketplaces with one of Anthropic's community names, such as `claude-community`. [Identify Anthropic's marketplaces by name](/docs/en/plugins/security#marketplace-tiers) lists them.
* **Third-party**: every other marketplace. A marketplace your coworker or your organization publishes is third-party.

Whatever the tier, a plugin you install can run code with your user privileges. Read [Plugin security and trust](/docs/en/plugins/security) for how to review a plugin before you install it.

Through [managed settings](/docs/en/settings#settings-files), an organization can allowlist or block marketplaces, force-install plugins, and turn off session-only loading. Read [Manage plugins for your organization](/docs/en/plugins/org) for those controls.

## Understand install scopes

You can enable a plugin for yourself, for everyone in a repository, or for yourself in one repository:

* **User scope**: enabled for you in every project on this computer
* **Project scope**: enabled for everyone who works in this repository, through the committed `.claude/settings.json`. Each collaborator still [installs it on their own machine](/docs/en/plugins/loading#enabled-in-project-settings-but-not-installed)
* **Local scope**: enabled for you in this repository only

A plugin you install at user scope in the terminal, the desktop app's local sessions, or the VS Code extension is available in the other two on that computer, because all three read the same settings files. See [Choose an install scope](/docs/en/plugins/install#choose-an-install-scope) for how to pick one.

A cloud session, including one in the browser at claude.ai/code, doesn't load the plugins in your local settings. For install steps in the terminal, VS Code, and the desktop app, and for what a cloud session loads, see [Install a plugin](/docs/en/plugins/install#install-a-plugin).

> [!NOTE]
>
> The same plugin format also installs on claude.ai and in Cowork, where a different set of components loads. For those surfaces, see [Plugins on claude.ai and in Cowork](https://claude.com/docs/plugins/overview) on claude.com and its [component support table](https://claude.com/docs/plugins/platform-support#compare-component-support-by-app).

## Next steps

Start by [installing a plugin](/docs/en/plugins/install) from Anthropic's official marketplace, which Claude Code adds the first time you start an interactive terminal session. To see what's available, run `/plugin` in a terminal session or browse [Claude Marketplace](https://claude.com/marketplace/plugins) on the web.

To build your own, [Create a plugin](/docs/en/plugins/create) starts with an empty directory and ends with a working plugin.

Once you've installed or built a plugin, these pages cover what comes next:

* **Share what you built**: [Publish and distribute a plugin](/docs/en/plugins/publish), through your own marketplace or [Anthropic's directory](/docs/en/plugins/publish#submit-to-anthropics-directory)
* **Check whether it works and is used**: [Test plugins with evals](/docs/en/plugin-evals) and [Measure plugin cost and usage](/docs/en/plugins/measure)
* **Run a marketplace**: [Create a marketplace](/docs/en/plugins/create-marketplace), then [Host and maintain a marketplace](/docs/en/plugins/host-marketplace)
* **Set plugin policy for an organization**: [Manage plugins for your organization](/docs/en/plugins/org)
* **Fix a problem**: [Troubleshoot plugins](/docs/en/plugins/troubleshooting)