# Publish and distribute a plugin
Source: https://code.claude.com/docs/en/plugins/publish

Publish a Claude Code plugin through your own marketplace or Anthropic's directory, with a pre-release checklist and how users get updates.

Publishing a Claude Code plugin means listing it in a marketplace, a JSON catalog that lists plugins and where to fetch each one, so that other people can install it by name and receive your updates. You can run your own marketplace or submit your plugin to Anthropic's directory. To share a plugin without publishing it, send people the plugin's directory or a `.zip` of it to load themselves.

This page is for the author of a working plugin who is ready to share it.

> [!NOTE]
>
> These cases are covered on other pages:
>
> * **Your plugin isn't finished yet**: start with [Create a plugin](/docs/en/plugins/create)
> * **You maintain a CLI or SDK with a plugin in an official marketplace**: see [Recommend your plugin from your CLI](/docs/en/plugins/cli-hints)

Start with [Choose how to distribute](#choose-how-to-distribute) to compare the distribution options. If you already know your route, go to [Prepare your plugin for release](#prepare-your-plugin-for-release), then follow your route's section for what to tell your users and how they receive your updates.

## Choose how to distribute

Choose a distribution option based on who needs to install the plugin:

| Route | Who can install | What you need | Do users get your updates automatically? |
| :- | :- | :- | :- |
| [No marketplace](#share-a-plugin-without-a-marketplace) | The people you send the plugin folder or a `.zip` of it | The plugin's folder | None. They load the copy you sent |
| [Your own marketplace](#publish-through-your-own-marketplace) | Anyone who can reach the repository, which can be a private one your team can clone | A git repository or other host with a `.claude-plugin/marketplace.json` that lists your plugin | Off |
| [Anthropic's directory](#submit-to-anthropics-directory) | People who add it on claude.ai or in Cowork. It also loads in their Claude Code sessions through [account sync](/docs/en/plugins/loading#synced-plugins) | A GitHub repository holding the plugin and a paid claude.ai plan to submit from | Yes, after the version you push is published |

Auto-update is a per-marketplace setting on the user's side that fetches new versions in the background.

## Prepare your plugin for release

Follow these steps before your first release so that the plugin works for its users. Before each later release, check the version, validate the plugin, and confirm the new version loads.

**1. Choose a permanent name**

Choose a kebab-case name such as `deploy-helper`, because `claude plugin validate` warns on other forms. Treat it as [permanent](#rename-or-remove-a-plugin), because users install, enable, and configure your plugin by `name@marketplace`.

Set `displayName` in `plugin.json` for the label users see.

**2. Decide how you'll version**

Either increment `version` in `plugin.json` on every release, or omit it in a git-hosted marketplace so Claude Code [uses the commit SHA](/docs/en/plugins/loading#versions-and-updates) instead.

If you set `version` and later push commits without changing it, users who added your marketplace from its repository keep the old copy. For them, `claude plugin update` prints `<name> is already at the latest version (1.0.0).`

**3. Validate**

In your shell, run `claude plugin validate --strict ./your-plugin`. A clean run prints `✔ Validation passed`.

* **In CI**: keep `--strict`, which also fails the run with exit code 1 on warnings such as an unknown manifest field or a missing `version`. Drop `--strict` if you chose to omit `version` in the previous step.
* **Paths**: validation reports component paths that don't start with `./`. Inside hook commands and MCP server configs, refer to files as `${CLAUDE_PLUGIN_ROOT}/...`. See [path rules](/docs/en/plugins/manifest-reference#path-rules).

**4. Install it from a local marketplace**

[Create a local marketplace](/docs/en/plugins/create-marketplace) that lists the plugin. In your shell, add it with `claude plugin marketplace add ./path-to-marketplace`, install the plugin from it, and start a session to confirm it loads.

To know whether an install loads your source directory or a cached copy, see [In-place and copied plugins](/docs/en/plugins/loading#in-place-and-copied-plugins).

**5. Fill in the metadata users see**

Set `description`, `author`, `homepage`, and `repository` in `plugin.json`, and add a `README.md` at the plugin root. `homepage` must parse as a URL. For what each field accepts, see the [manifest reference](/docs/en/plugins/manifest-reference#fields).

**6. Run your eval suite**

If you have an [eval suite](/docs/en/plugin-evals), run `claude plugin eval` in your shell to catch regressions when you change the plugin.

## Share a plugin without a marketplace

If the plugin is in a git repository, people can clone it and load the checkout, or start Claude Code from their shell with `--plugin-url` pointed at a `.zip` you attach to a release. To get your next version they pull or download again. If it isn't in a repository, send them the directory or a `.zip` of it. They load it in one of two ways:

* **For one session**: they start Claude Code from their shell with `claude --plugin-dir ./deploy-helper`, where the path is the clone, the unzipped folder, or the `.zip` itself. See [Flags that load a plugin for one session](/docs/en/plugins/cli-reference#flags-that-load-a-plugin-for-one-session).
* **For every session**: they move the plugin directory, with its `.claude-plugin/plugin.json`, under `~/.claude/skills/`. From then on Claude Code loads it at startup, unless their administrator has [blocked skills-directory plugins](/docs/en/plugins/loading#skills-directory-plugins-blocked-by-managed-settings).

To let your users install by name and update with a command, [publish through your own marketplace](#publish-through-your-own-marketplace).

### Ship a plugin with your own tool

If you maintain a CLI or SDK, publish the plugin in a marketplace and have your installer or post-install message run or print the two commands a user needs: `claude plugin marketplace add <source>`, then `claude plugin install <name>@<marketplace>`. For in-session discovery when someone uses your tool, see [Recommend your plugin from your CLI](/docs/en/plugins/cli-hints).

## Publish through your own marketplace

Your own marketplace is a `.claude-plugin/marketplace.json` file that lists your plugin, added to a git repository. Once the file is in the repository, the plugin is published, with no submission form. You can keep the file in the plugin's own repository or in a separate one.

### Add the marketplace file to your repository

To publish from the plugin's own repository, save the marketplace file beside `plugin.json` in `.claude-plugin/`, with one entry whose `source` is `"./"`, the repository root. Give the entry the same `name` as `plugin.json`, per [Keep the entry name and the manifest name the same](/docs/en/plugins/create-marketplace#keep-the-entry-name-and-the-manifest-name-the-same):

```json .claude-plugin/marketplace.json theme={null}
{
  "name": "your-marketplace",
  "owner": { "name": "Your Name" },
  "plugins": [
    { "name": "deploy-helper", "source": "./" }
  ]
}
```

Replace `your-marketplace` with a name that other authors are unlikely to pick, because a user [can't have two marketplaces with the same name](/docs/en/plugins/marketplace-reference#marketplace-file). In your shell, run `claude plugin validate .` in the repository before you push. For what the run checks, see [Validate a directory](/docs/en/plugins/cli-reference#validate-a-directory).

[Create a marketplace](/docs/en/plugins/create-marketplace) covers the layout with several plugins in one repository.

### Control who can install

Anyone who can clone the repository can install from it, so if the repository is private, the marketplace is private too. For hosts other than a git repository, see [Host a marketplace](/docs/en/plugins/host-marketplace). To reach everyone at a company, including those who don't use git, see [Roll out to a whole company](/docs/en/plugins/host-marketplace#roll-out-to-a-whole-company).

### Tell users how to install

Tell your users to add the marketplace and then install the plugin from their shell, replacing the source and names with yours:

* Add the marketplace once: `claude plugin marketplace add your-org/your-marketplace`, where the argument is a GitHub `owner/repo` shorthand, a URL, or a path
* Install the plugin: `claude plugin install deploy-helper@your-marketplace`
* Or do both from inside a session: `/plugin install deploy-helper --marketplace your-org/your-marketplace`. Requires Claude Code v2.1.275 or later. See [Add a marketplace and install in one command](/docs/en/plugins/install#add-a-marketplace-and-install-in-one-command)
* Or do both from the shell in one command: `claude plugin install deploy-helper --marketplace your-org/your-marketplace`. Requires Claude Code v2.1.292 or later

### Ship updates to users

Users receive a release when they ask for it or when auto-update is on for your marketplace:

* **On request**: `claude plugin update deploy-helper@your-marketplace` in the user's shell refreshes the marketplace and installs the new copy when your plugin's version has changed
* **Auto-update**: off by default for your marketplace. See [Turn on auto-update](/docs/en/plugins/host-marketplace#turn-on-auto-update). Once on, it does the same as `claude plugin update` on a delay after the session starts

[Install plugins](/docs/en/plugins/install#keep-plugins-updated) covers the user-side commands, and [when auto-update runs](/docs/en/plugins/loading#when-auto-update-runs) covers the timing.

## Submit to Anthropic's directory

[Anthropic's directory](https://claude.ai/directory) is the catalog that users browse on claude.ai and in Cowork to add plugins and connectors. Your listing also reaches Claude Code users. You submit from the developer portal at [claude.ai/directory/manage](https://claude.ai/directory/manage), and [Submit a plugin](https://claude.com/docs/plugins/submit#submit-a-plugin) on claude.com walks through the portal.

Anthropic's official marketplace, `claude-plugins-official`, doesn't take submissions through the directory portal.

To submit a plugin, follow these steps:

**1. Confirm you can submit**

Submitting requires a paid claude.ai plan. On Team and Enterprise, you also need a [role that can submit](https://claude.com/docs/directory/publish#confirm-you-can-submit-to-the-directory), such as Owner.

**2. Check which plugin components your organization can include**

If your organization isn't [Verified](https://claude.com/docs/directory/publish#prepare-for-review), the directory refuses a plugin that includes certain components, such as a hook or a local MCP server. Remove these components before you submit, or publish through [your own marketplace](#publish-through-your-own-marketplace) instead.

**3. Validate the plugin locally**

To find [problems that would get a submission refused](/docs/en/plugins/cli-reference#check-a-plugin-against-anthropics-directory), run this command in your shell, replacing `./your-plugin` with the path to your plugin directory:

```bash theme={null}
claude plugin validate ./your-plugin --profile directory
```

The `--profile directory` flag requires Claude Code v2.1.305 or later.

**4. Work through the pre-submission checklist**

The `claude plugin validate` command runs a subset of Anthropic's directory checks, so also work through the [plugin pre-submission checklist](https://claude.com/docs/plugins/pre-submission-checklist#run-the-checks-before-you-submit) on claude.com.

**5. Check which components load outside Claude Code**

To see which of your plugin's components load on claude.ai and in Cowork, check the [component support table](https://claude.com/docs/plugins/platform-support#compare-component-support-by-app) on claude.com.

**6. Submit in the developer portal**

Open the developer portal at [claude.ai/directory/manage](https://claude.ai/directory/manage) and follow [Submit a plugin](https://claude.com/docs/plugins/submit#submit-a-plugin) on claude.com.

The rest of the process is documented on claude.com:

* [Prepare for review](https://claude.com/docs/directory/publish#prepare-for-review): what happens to each version before it's published
* [Submit your plugin, and your MCP server as a connector](https://claude.com/docs/directory/publish#submit-your-plugin-and-your-mcp-server-as-a-connector): what you can submit
* [Move an earlier submission to the developer portal](https://claude.com/docs/directory/publish#move-an-earlier-submission-to-the-developer-portal): what to do if you submitted a plugin through one of the earlier submission forms, before the portal existed

### How a listed plugin reaches Claude Code users

A person who installs your plugin from the directory on claude.ai has it on their account, and Claude Code loads it as `<name>@synced`. [Plugins synced from claude.ai](/docs/en/plugins/loading#synced-plugins) covers what they see and how they turn it off.

## Ship updates, renames, and removals

### Release a new version

If you publish through your own marketplace and your `plugin.json` sets `version`, increment it and push. Users who run `claude plugin update` or have auto-update on then receive the new version, as described under [Ship updates to users](#ship-updates-to-users). For a directory listing, see [Update a published plugin](https://claude.com/docs/plugins/submit#update-a-published-plugin).

### Tag a release

Tag the release in git when other plugins declare a version range on yours, because those ranges resolve against tags.

To tag, run `claude plugin tag` in your shell from the plugin directory. It creates a `{name}--v{version}` tag. Add `--push` to send the tag to `origin`. The [`plugin tag` reference](/docs/en/plugins/cli-reference#plugin-tag) lists its flags.

### Offer an earlier compatible release

To keep serving users whose Claude Code version is outside your newest release's [`engines` range](/docs/en/plugins/manifest-reference#fields), tag an earlier release that supports their version. Those users can then get that release when they install from your marketplace or update from a lower version. They need Claude Code v2.1.323 or later.

For a `github`, `url`, `git-subdir`, or relative-path [source](/docs/en/plugins/marketplace-reference#plugin-sources), set up your tags and marketplace entry so that Claude Code can find the release:

* **Tag each release**: set `version` in `plugin.json`, then [create and push a tag](/docs/en/plugins/dependencies#create-a-release-tag) in [the repository that hosts the plugin](/docs/en/plugins/dependencies#tag-plugin-releases-for-version-resolution). To tag a past release, check out its commit first
* **Keep a compatible release among your five highest tags**: Claude Code tries up to five, highest first. It skips pre-release versions and tags at or above the out-of-range release's version, so increment `version` when you change the range
* **Match the names**: give the entry the same `name` as `plugin.json`, because Claude Code looks up tags by the entry's name
* **Leave `engines` out of the entry**: set the range in `plugin.json`. Claude Code applies the entry's range to an earlier release that sets none, which can exclude those users
* **Leave the source unpinned**: omit `ref` and `sha` from the source. For a relative path, tell users to add your marketplace's git repository without a ref such as `#stable`
* **Plan for users with no GitHub SSH key**: for a source written as `owner/repo`, or a relative path in a marketplace added that way, tell them to set [`CLAUDE_CODE_PLUGIN_PREFER_HTTPS=1`](/docs/en/env-vars#variables) so that the tag lookup uses HTTPS

To test the setup:

1. [Install a Claude Code version](/docs/en/setup#install-a-specific-version), v2.1.323 or later, that the earlier release supports and the newest doesn't.
2. Add the marketplace from its git host.
3. With the plugin not yet installed, run `claude plugin install deploy-helper@your-marketplace` in your shell.
4. Look for text such as `Installed 1.4.0, the newest that works on your version`.

### Rename or remove a plugin

Never change a published plugin's `name`. After a rename, users who already installed it lose the plugin, because their install is recorded under the old name. A `renames` entry in your marketplace file migrates them instead. Change `displayName` when you want a different label.

If a rename is unavoidable, use the marketplace file's `renames` map so that existing installs migrate instead of failing with [`Plugin "<name>" not found in marketplace`](/docs/en/plugins/troubleshooting#plugin-not-found-in-marketplace). To remove a plugin from the marketplace, or for the full `renames` details, see [Rename or remove a plugin](/docs/en/plugins/host-marketplace#rename-or-remove-a-plugin) on the hosting page. The [marketplace reference](/docs/en/plugins/marketplace-reference#top-level-fields) has the field.

## Declare dependencies

If your plugin needs another plugin from the same marketplace to be enabled, list it in the `dependencies` array of `plugin.json`. Each entry is a bare name or an object with a semver `version` range. When a user installs your plugin, Claude Code installs and enables the dependency too.

[Plugin dependencies](/docs/en/plugins/dependencies) covers the range syntax and cross-marketplace dependencies.

## Next steps

* [Host and maintain a marketplace](/docs/en/plugins/host-marketplace): release new versions and keep users up to date
* [Plugin dependencies](/docs/en/plugins/dependencies): declare and version the plugins yours relies on
* [Recommend your plugin from your CLI](/docs/en/plugins/cli-hints): prompt Claude Code users of your CLI to install the plugin
* [Measure plugin cost and usage](/docs/en/plugins/measure): see what your plugin costs in context and where its usage shows up