# Recommend plugins for your org
Source: https://code.claude.com/docs/en/plugins/relevance

Add a relevance block to marketplace plugin entries so Claude Code suggests them when a user's work matches, and allowlist the marketplace in managed settings.

Claude Code can suggest installing a plugin from your organization's marketplace when a user's session matches signals you define for that plugin. Signals include the working directory, files Claude has read, and commands Claude has run. You define them by adding a `relevance` block to the plugin's entry in `marketplace.json`.

A marketplace operator writes the `relevance` entries. An administrator then allowlists the marketplace in managed settings. In the terminal, users see no suggestions from a marketplace until it's allowlisted.

> [!NOTE]
>
> These cases are covered on other pages:
>
> * **You want to install plugins**: see [Install and manage plugins](/docs/en/plugins/install)
> * **You want to turn suggestions off**: see [Understand how plugin relevance works](#understand-how-plugin-relevance-works), or for the suggestions Claude makes in the conversation, [Turn off plugin suggestions](/docs/en/claude-code-on-the-web#turn-off-plugin-suggestions)

Start with the sections for your role:

* **Marketplace operators**: read [how suggestions work](#understand-how-plugin-relevance-works), then [add relevance to a plugin entry](#add-relevance-to-a-plugin-entry) and [validate your marketplace](#validate-your-marketplace)
* **Administrators**: [enable suggestions in managed settings](#enable-suggestions-in-managed-settings)

## Understand how plugin relevance works

Each plugin entry in `marketplace.json` can include a `relevance` object. The object names a topic and one or more signals. A signal is a pattern that Claude Code tests against the current session, such as the working directory or files Claude has read.

Signal matching happens locally on the user's machine and adds no network traffic. Claude Code doesn't report which signals matched or their values to Anthropic or to the marketplace operator.

When a signal matches and the plugin isn't already installed, Claude Code suggests the plugin in these places:

* **Spinner tip**: a message with the `/plugin install` command appears below the spinner while Claude is responding.
* **Session-start notification**: if a `cwd` signal matches the working directory, a one-line notification appears before the user sends a first message.
* **`/plugin` Discover tab**: the plugin is pinned to the top of the Discover list.

[Preview what the user sees](#preview-what-the-user-sees) shows the exact text of each and how often they repeat.

Claude Code doesn't install the plugin automatically.

The spinner tip and the session-start notification both stop appearing when the user or project sets [`spinnerTipsEnabled`](/docs/en/settings-reference#spinnertipsenabled) to `false`, or when a [`spinnerTipsOverride`](/docs/en/settings-reference#spinnertipsoverride) with `excludeDefault` replaces the built-in tips. The Discover-tab pin isn't affected by either setting.

## Add relevance to a plugin entry

Add a `relevance` object to the plugin's entry in your `marketplace.json`. The following example declares that the `terraform-helpers` plugin is relevant when Claude reads a `.tf` file or runs `terraform`:

```json theme={null}
{
  "name": "your-marketplace",
  "owner": { "name": "Your Org" },
  "plugins": [
    {
      "name": "terraform-helpers",
      "source": "./plugins/terraform-helpers",
      "description": "Your organization's Terraform conventions and helpers",
      "relevance": {
        "topic": "Terraform",
        "signals": {
          "cli": ["terraform"],
          "filesRead": ["**/*.tf"]
        }
      }
    }
  ]
}
```

While none of its signals match, the plugin keeps its normal position in the Discover list and doesn't appear as a spinner tip.

To check the block before publishing, [validate your marketplace](#validate-your-marketplace).

## Field reference

The `relevance` object and its nested `signals` object accept the fields in the following tables.

Older clients still load a marketplace that uses `relevance` fields they don't recognize, because unknown fields under `relevance` and `relevance.signals` are ignored at load time. A recognized field whose value exceeds its limit in the [field reference](#field-reference) invalidates the whole plugin entry, and users can't install that plugin from the marketplace until you fix it; `claude plugin validate` reports the same limits.

### `relevance`

| Field | Type | Description |
| :- | :- | :- |
| `topic` | string | Optional. The phrase that fills "Working with *topic*?" in the spinner tip. Defaults to the plugin name with each hyphen segment capitalized. Maximum 64 characters. |
| `signals` | object | Matchers that determine when the plugin is relevant. Claude Code suggests the plugin only if at least one signal is set. See [`relevance.signals`](#relevance-signals). |

The `topic` is often the product name, for example `Terraform`. Use a domain such as `design` when the plugin name doesn't sound natural as a topic.

### `relevance.signals`

The `signals` object accepts the following fields.

| Field | Type | Description | Limit |
| :- | :- | :- | :- |
| `cwd` | array of strings | Glob patterns matched against the session's working directory. See [working directory matching](#working-directory-matching). | 10 patterns of 256 characters each |
| `cli` | array of strings | Command names from shell commands Claude has run this session, for example `["terraform"]`. Exact match. See [command name matching](#command-name-matching). | 10 entries of 64 characters each |
| `hosts` | array of strings | Hostnames seen in `http://` or `https://` URLs in Bash commands this session, for example `["registry.terraform.io"]`. Bare lowercase hostname only: no scheme, port, or path. Exact case-insensitive match. | 20 entries of 128 characters each |
| `filesRead` | array of strings | Glob patterns matched against the paths of files Claude has read this session, for example `["**/*.tf"]`. Forward-slash normalized and case-insensitive. | 10 patterns of 256 characters each |
| `manifestDeps` | array of objects | Dependencies declared in package manifests Claude has read this session. Each entry is `{ "file": "...", "pattern": "..." }`, where both values are regular expressions. See [manifest dependency matching](#manifest-dependency-matching). | 10 entries, each value at most 256 characters. Manifest files larger than 512 KB are skipped |

The `filesRead` and `manifestDeps` signals also match against files Claude has written or edited this session and against the project's auto-loaded `CLAUDE.md` memory files.

#### Working directory matching

`cwd` is the only signal that can match at session start, before the user sends a first message.

Claude Code matches each `cwd` pattern as follows:

* The pattern is matched against the working directory as an absolute path. When the session is inside a git repository, it's also matched against the working directory's path relative to the repository root.
* Matching is forward-slash normalized and case-insensitive.
* Every pattern matches the directory itself and everything under it, so `infra`, `infra/`, and `infra/**` behave identically.

#### Command name matching

Claude Code records one command name for each shell command Claude runs: the first token after any leading environment variable assignments and `sudo`. Compound commands contribute only their leading command, so `cd infra && terraform plan` records `cd`, not `terraform`.

#### Manifest dependency matching

Each `manifestDeps` entry pairs two JavaScript `RegExp` source strings:

* `file`: matched case-insensitively against the manifest file's path. The path is typically absolute, so anchor the pattern at the end rather than the start. Paths aren't separator-normalized for this signal, so Windows paths use backslashes.
* `pattern`: matched case-sensitively against that file's contents.

The following example uses `manifestDeps` to suggest your plugin once Claude has read a `package.json` that depends on your SDK's npm package, named `<SDK_PACKAGE>` here.

```json theme={null}
{
  "name": "your-plugin",
  "source": "./plugins/your-plugin",
  "relevance": {
    "signals": {
      "manifestDeps": [
        {
          "file": "[/\\\\]package\\.json$",
          "pattern": "\"<SDK_PACKAGE>\"\\s*:"
        }
      ]
    }
  }
}
```

In this example, the `file` pattern uses `[/\\\\]` so it matches both forward-slash and backslash path separators, and `\\.` so the dot is literal. In JSON, each backslash in the regular expression is written twice.

## Validate your marketplace

In your shell, run `claude plugin validate` against your marketplace directory to check the `relevance` block before publishing:

```bash theme={null}
claude plugin validate ./my-marketplace
```

The validator reports errors and warnings on the `relevance` block, including these:

* Reports unknown keys under `relevance` and `relevance.signals` as warnings
* Flags a `relevance` value that isn't an object
* Rejects a `signals.hosts` entry that includes a scheme, port, or path

Each finding prints with the path of the field it concerns, and the output ends with `Validation passed`, `Validation passed with warnings`, or `Validation failed`.

## Enable suggestions in managed settings

In the terminal, users see no suggestions from a marketplace until an administrator allowlists it in [managed settings](/docs/en/plugins/org), even when its `marketplace.json` declares `relevance`.

To allowlist a marketplace, edit your managed settings as follows:

* Add the marketplace name to `pluginSuggestionMarketplaces`.
* For any marketplace other than the official Anthropic marketplace, also declare the marketplace source, either as that name's entry in [`extraKnownMarketplaces`](/docs/en/plugins/org#require-a-marketplace-and-its-plugins) or as an entry in [`strictKnownMarketplaces`](/docs/en/plugins/org#allowlist-with-strictknownmarketplaces).

On a machine where the marketplace isn't registered, or is registered under the allowlisted name from a different source, no suggestions from it appear. The source check stops an unrelated source from registering under an allowlisted name to get its plugins suggested across your org.

The following `managed-settings.json` registers an org marketplace from a GitHub repository and enables its suggestions:

```json theme={null}
{
  "extraKnownMarketplaces": {
    "your-marketplace": {
      "source": {
        "source": "github",
        "repo": "your-org/your-marketplace"
      }
    }
  },
  "pluginSuggestionMarketplaces": ["your-marketplace"]
}
```

The official marketplace's name can only register from the official Anthropic source, so it needs no source declaration. For the official marketplace, allowlist the name alone:

```json theme={null}
{
  "pluginSuggestionMarketplaces": ["claude-plugins-official"]
}
```

## Preview what the user sees

When a plugin's `relevance` signal matches during a session, the tip below the spinner reads:

```text theme={null}
Working with Terraform? Install the terraform-helpers plugin:
/plugin install terraform-helpers@your-marketplace
```

When a `cwd` signal matches at session start, the one-line notification reads:

```text theme={null}
plugin suggestion: terraform-helpers@your-marketplace · /plugin
```

In the `/plugin` Discover tab, the plugin is pinned above the other results with an annotation that names the matching signal, such as `suggested for this directory` or `suggested for terraform commands`.

Claude Code limits how often it suggests a given plugin:

* The suggestion appears at most once every three sessions across the spinner tip and the session-start notification combined.
* The session-start notification stops appearing once the spinner tip and the notification have shown the plugin a combined total of two times.
* Neither the spinner tip nor the session-start notification repeats once the plugin is installed.
* The Discover tab pins the plugin the first time the user opens the tab while the plugin's signals match. Claude Code records that in `~/.claude.json`, so every later time the user opens `/plugin` on that machine, the plugin appears in normal order.

## See also

* [Host a marketplace](/docs/en/plugins/host-marketplace): run the marketplace that hosts your plugins
* [Marketplace reference](/docs/en/plugins/marketplace-reference#plugin-entries): every field a plugin entry accepts
* [Recommend your plugin from your CLI](/docs/en/plugins/cli-hints): prompt users from your own CLI instead of from Claude Code's session signals
* [Manage plugins for your organization](/docs/en/plugins/org): `extraKnownMarketplaces`, `strictKnownMarketplaces`, and the rest of the plugin policy keys