# Plugin security and trust
Source: https://code.claude.com/docs/en/plugins/security

Decide whether to trust a plugin before you install it, from what a plugin can do on your machine to how to review one and remove it.

A Claude Code plugin you install can execute arbitrary code on your machine with your user privileges.

You install a plugin from a marketplace, which is the catalog Claude Code fetches it from. Some marketplace names are [reserved for Anthropic's own marketplaces](#marketplace-tiers), and every other marketplace is third-party. A marketplace's name doesn't tell you what each plugin in it does, so [review a plugin before you install it](#review-a-plugin-before-you-install) whichever marketplace it comes from.

Read this page if you're deciding whether to install a plugin, or if you review tools before your team can use them.

> [!NOTE]
>
> These cases are covered on other pages:
>
> * **Claude Code's own security model**: see [Security](/docs/en/security)
> * **Restricting or requiring plugins for an organization**: see [Manage plugins for your organization](/docs/en/plugins/org)
> * **The `security-guidance` or `claude-security` plugins**: this page isn't about them. See [`security-guidance`](/docs/en/security-guidance) and [`claude-security`](/docs/en/claude-security)

Start with [what a plugin can do](#understand-what-a-plugin-can-do) and [which marketplaces are Anthropic's](#marketplace-tiers), then [review the plugin before you install it](#review-a-plugin-before-you-install).

## Understand what a plugin can do

A plugin can carry content that runs code on your machine with your user privileges and content that enters Claude's context as instructions, so [review a plugin before you install it](#review-a-plugin-before-you-install). Here's what an installed plugin can do:

* **Hooks**: a plugin's [hooks](/docs/en/hooks) run as shell commands at points in Claude Code's lifecycle, such as before or after a tool call.
* **Monitors**: a plugin's [monitors](/docs/en/plugins/components#monitors) run as background shell commands that Claude Code starts on its own when the session starts, when you reload plugins, or the first time a named skill runs.
* **Mods**: a plugin's [mod](/docs/en/plugins/mods/overview) runs JavaScript inside Claude Code with your permissions. To list what a mod does before you install it, see [Decide whether to trust a mod](/docs/en/plugins/mods/overview#decide-whether-to-trust-a-mod).
* **MCP and LSP servers**: Claude Code connects to the [MCP servers](/docs/en/mcp) an enabled plugin declares and gives Claude their tools. A stdio MCP server runs as a process that Claude Code starts on your machine. Claude Code also starts the language servers the plugin declares.
* **`bin/` directory**: Claude Code adds each enabled plugin's `bin/` directory to the `PATH` of the Bash tool's shell, so Claude's Bash commands can run any executable there. A command that Claude runs with the [PowerShell tool](/docs/en/tools-reference#powershell-tool) gets those directories on its `PATH` when it runs outside the [sandbox](/docs/en/sandboxing), and not when it runs inside it.
* **Skills, commands, and agents**: these enter Claude's context as instructions, so they influence what Claude does with the tools it already has.
* **Updates**: when auto-update is on for the marketplace you installed a plugin from, Claude Code updates that plugin in the background, so the files you reviewed can change on disk. [When auto-update runs](/docs/en/plugins/loading#when-auto-update-runs) has the timing. To turn auto-update on or off per marketplace, see [Keep plugins updated](/docs/en/plugins/install#keep-plugins-updated).

Claude Code's [permission rules](/docs/en/permissions) and [sandbox](/docs/en/sandboxing) cover the tool calls Claude makes, not the code a plugin runs by itself:

* **Hooks, monitors, and server processes**: command hooks and monitors are shell commands that run with your full user permissions. Claude Code runs hooks, monitors, MCP servers, LSP servers, and the processes a [mod](/docs/en/plugins/mods/overview#what-a-mod-can-reach) starts outside the sandbox.
* **Claude's tool calls**: a call to one of the plugin's MCP tools, and a Bash command that runs an executable from the plugin's `bin/`, are tool calls, so your permission rules apply to them. For what a mod can do to a tool call, see [Decide whether to trust a mod](/docs/en/plugins/mods/overview#decide-whether-to-trust-a-mod).

Installing a plugin also enables it, unless its manifest or marketplace entry sets [`defaultEnabled: false`](/docs/en/plugins/install#choose-an-install-scope) and you haven't enabled it yourself.

To remove a plugin you no longer trust, see [Remove a plugin you no longer trust](#remove-a-plugin-you-no-longer-trust).

## Identify Anthropic's marketplaces by name

A marketplace's name places it in one of three tiers: official, community, or third-party. Claude Code accepts the official and community names for marketplaces sourced from `github.com/anthropics/` repositories. A marketplace that a coworker or your organization publishes is third-party.

The table lists which names fall in each tier:

| Tier | Which marketplaces |
| :- | :- |
| Official | The [official marketplace names](#official-marketplace-names), such as `claude-plugins-official` |
| Community | `claude-community`, `claude-plugins-community`, and `healthcare` |
| Third-party | Every other marketplace |

Where the `claude-community` catalog pins a plugin to a commit SHA, which it does for nearly every entry, Claude Code refuses to install a different commit.

### Official marketplace names

These marketplace names make up the official tier:

* `claude-plugins-official`
* `claude-code-marketplace`
* `claude-code-plugins`
* `anthropic-marketplace`
* `anthropic-plugins`
* `agent-skills`
* `anthropic-agent-skills`
* `life-sciences`
* `knowledge-work-plugins`
* `claude-for-legal`
* `claude-for-financial-services`
* `financial-services-plugins`
* `first-party-plugins`
* `claude-tag-plugins`

To browse the official marketplace or move off a deprecated one, see [Anthropic's marketplaces](/docs/en/plugins/anthropic-marketplaces).

## Review a plugin before you install

Before you install a plugin, look at what it adds and where it comes from.

**1. Check the marketplace's source**

In your shell, run `claude plugin marketplace list` to print the source each marketplace was added from, such as a GitHub repository or a directory.

**2. Read the details pane**

In a Claude Code session, run `/plugin` and select the plugin. The details pane shows a **Will install** section listing the plugin's commands, agents, skills, hooks, and MCP and LSP servers. For a plugin Anthropic has no published component data for, the section shows what the marketplace entry declares, or a note: `Components will be discovered at installation` for a plugin stored inside the marketplace, or `Component summary not available for remote plugin` for one fetched from elsewhere.

**3. Read the plugin's source**

In the details pane, select **Open homepage** or **View on GitHub** below the install options. If the pane offers neither, open the marketplace repository you found in the first step. Find the plugin's directory there. The **Will install** section shows that a hook exists but not what it runs, so read these files in the plugin's directory:

* **`hooks/hooks.json`**: the command each hook runs
* **`.mcp.json`**: each server's command or URL
* **`bin/`**: every file in the directory

**4. List what the plugin contains**

Clone the repository that holds the plugin's directory, then run `claude --plugin-dir <plugin directory> plugin details <plugin name>` in your shell to see what Claude Code finds in it. The command reads the plugin's files without starting a session and prints a `Component inventory` listing the plugin's skills and commands, agents, hooks with each hook's event, and MCP and LSP servers.

After you install a plugin, run `claude plugin details <plugin name>` in your shell to print the same `Component inventory` for the installed copy under `~/.claude/plugins/cache/<marketplace>/<plugin>/<version>/`.

### Remove a plugin you no longer trust

In your shell, run [`claude plugin uninstall <plugin>`](/docs/en/plugins/cli-reference#plugin-uninstall) with the `--scope` you installed it at. Add `--prune` to also remove auto-installed [dependencies](/docs/en/plugins/dependencies) that no remaining plugin needs. Then restart any open sessions, which still run the plugin.

Check what the uninstall removed and what it left:

* **Persistent data**: by default, uninstalling the plugin's only remaining installation also deletes its persistent data directory. For `--keep-data` and the other cases where it's kept, see [plugin uninstall](/docs/en/plugins/cli-reference#plugin-uninstall).
* **Cached files**: the plugin's files stay on disk under `~/.claude/plugins/cache/` for at least 14 days before a [background sweep removes them](/docs/en/plugins/loading#cleanup-of-previous-versions). After you uninstall your last plugin, orphaned directories stay until you install another. To delete the files now, remove the plugin's directory under `~/.claude/plugins/cache/<marketplace>/<plugin>/` yourself.
* **MCP sign-ins**: the sign-in tokens for the plugin's MCP servers can remain on your computer, and the uninstall doesn't revoke them. If the service you signed in to lists connected apps, remove Claude Code there.
* **The marketplace**: if you don't trust the marketplace's owner either, [remove the marketplace](/docs/en/plugins/install#manage-marketplaces) too.

## Recognize when Claude Code refuses or warns

The details pane you open from the **Discover** or **Marketplaces** tab in `/plugin` shows the same trust warning for each plugin. Claude Code refuses instead of warning in cases such as those under [Untrusted marketplace sources and failed integrity checks](#untrusted-marketplace-sources-and-failed-integrity-checks).

### Trust warning before you install

The warning reads the same whatever marketplace the plugin comes from:

```text theme={null}
Plugins can run code on your computer, with access to your files and shell. Make sure you trust a plugin before installing, updating, or using it. Anthropic does not control what MCP servers, files, or other software are included in plugins and cannot verify that they will work as intended or that they won't change. See each plugin's homepage for more information.
```

If your organization sets `pluginTrustMessage` in [managed settings](/docs/en/plugins/org), Claude Code appends that text to the warning.

### Permissions warning after you install

When `claude plugin install` or `claude plugin enable` prints `Review what <plugin> can do`, read the lines under it. They list broad permissions the plugin gives itself, such as running any shell command without asking. If you don't accept them, [remove the plugin](#remove-a-plugin-you-no-longer-trust). The warning needs [feature-flag fetching](/docs/en/env-vars#features-that-need-feature-flag-fetching).

The warning doesn't list everything a plugin can run, such as MCP servers, so [review each plugin](#review-a-plugin-before-you-install) before you install it.

### Untrusted marketplace sources and failed integrity checks

Claude Code refuses to load a marketplace or to install a plugin in these cases, each with its own error message:

* **Untrusted marketplace source**: when a marketplace you added uses an [official or community name](#marketplace-tiers) but its source is outside `github.com/anthropics/`, Claude Code stops loading the marketplace and the plugins you installed from it. The error is [Marketplace is registered from an untrusted source](/docs/en/errors#marketplace-is-registered-from-an-untrusted-source).
* **Archive integrity**: when a marketplace entry pins an [`archive` source](/docs/en/plugins/marketplace-reference#archive-plugin-source) to a `sha256` digest and the downloaded file's digest doesn't match it, Claude Code refuses the install. The error is [Plugin archive integrity check failed](/docs/en/errors#plugin-archive-integrity-check-failed).

The `sha256` pin is separate from the community catalog's commit SHA pin, which selects the git commit to check out.

## Enforce plugin controls for your organization

With [managed settings](/docs/en/plugins/org), an administrator can enforce these plugin controls:

* Allowlist or blocklist marketplace sources
* Force-enable plugins
* Turn off the `--plugin-dir` and `--plugin-url` flags and the `CLAUDE_CODE_PLUGIN_DIRS` variable
* Limit hooks to those from managed settings and force-enabled plugins
* Stop plugins from members' claude.ai accounts from loading in terminal sessions, with [`syncClaudeAiPlugins`](/docs/en/plugins/org#control-matrix)

The [control matrix](/docs/en/plugins/org#control-matrix) says what each key does and doesn't cover.

## Find plugins in telemetry

If your organization exports Claude Code's [OpenTelemetry events](/docs/en/monitoring-usage) to its own backend, the [marketplace tiers](#marketplace-tiers) decide which plugin names appear in the following records:

* **[Plugin loaded event](/docs/en/monitoring-usage#plugin-loaded-event)**: the event reports official-tier plugin and marketplace names as they are. For the community and third-party tiers, `plugin.name` and `marketplace.name` are the literal string `third-party` unless you set `OTEL_LOG_TOOL_DETAILS=1`.
* **Plugin scope**: the loaded event's `plugin.scope` still reports where the plugin came from, such as `org` for a plugin your managed settings enable or `user-local` for any other third-party plugin. The [plugin loaded event](/docs/en/monitoring-usage#plugin-loaded-event) lists every value.
* **[Plugin installed event](/docs/en/monitoring-usage#plugin-installed-event)**: unless you set `OTEL_LOG_TOOL_DETAILS=1`, the event omits the name fields for non-official plugins instead of reporting `third-party`.
* **[Claude Code Analytics API](https://platform.claude.com/docs/en/api/admin/analytics/plugins/list)**: Claude Code reports plugins from the official and community tiers by name and reports every other plugin as `third-party`.

## Next steps

* [Manage plugins for your organization](/docs/en/plugins/org): restrict which marketplaces users can install from and require the ones you trust
* [Install and manage plugins](/docs/en/plugins/install): review a plugin's details pane before you choose a scope
* [Anthropic's marketplaces](/docs/en/plugins/anthropic-marketplaces): which marketplace names are Anthropic's
* [Security](/docs/en/security): Claude Code's own security model