# Troubleshoot plugins
Source: https://code.claude.com/docs/en/plugins/troubleshooting

Fix plugin errors in Claude Code. Find the exact message you saw, grouped by stage from where /plugin runs through install and org policy.

This page lists error messages and symptoms for Claude Code plugins and for marketplaces, the catalogs Claude Code installs plugins from. Each entry gives the cause and one fix.

Where a message names a plugin or marketplace, the entry shows a placeholder such as `<name>` instead.

Use this page whether you install plugins, build them, host a marketplace, or administer plugins for an organization.

> [!NOTE]
>
> These cases are covered on other pages:
>
> * **Why scopes, the cache, and precedence behave the way they do**: read [Plugin loading reference](/docs/en/plugins/loading)
> * **Looking up a flag, field, or command**: use the [plugin commands reference](/docs/en/plugins/cli-reference), the [manifest reference](/docs/en/plugins/manifest-reference), or the [marketplace reference](/docs/en/plugins/marketplace-reference)
> * **A `hooks module not loaded` or `hooks module did not load` message**: the plugin is a [mod](/docs/en/plugins/mods/overview), so read [The mod doesn't load](/docs/en/plugins/mods/troubleshoot#the-mod-doesn’t-load)

Search for the exact message you saw. Each message is listed under the stage that produces it, which isn't always the command you ran. For example, an install can fail because a marketplace is missing, so that message is under [Add a marketplace](#add-a-marketplace).

## Find where `/plugin` runs

`/plugin` is a command you type inside a running Claude Code session, and it opens an interactive panel.

### `/plugin isn't available in this environment`

You typed `/plugin` where it can't run, such as in [non-interactive mode](/docs/en/headless) with `claude -p` or in the Agent SDK.

Install the plugin from the surface you're on instead:

* **VS Code extension**: use the **VS Code** tab under [Install a plugin](/docs/en/plugins/install#install-a-plugin)
* **A terminal you have access to**: run `claude` and type `/plugin` there, or run `claude plugin install <plugin>@<marketplace>` in your shell without starting a session

### `zsh: no such file or directory: /plugin`

You typed `/plugin ...` at a shell prompt, and the shell reported that no file named `/plugin` exists. Bash reports `bash: /plugin: No such file or directory`.

`/plugin` is a command you type inside a Claude Code session, not at the shell prompt. Start a session and type the same command there:

```shell theme={null}
claude
```

Then, at the Claude Code prompt:

```text theme={null}
/plugin install <plugin>@<marketplace>
```

If the install fails, find the message under [Add a marketplace](#add-a-marketplace) or [Install a plugin](#install-a-plugin).

To install from the shell without starting a session, run `claude plugin install <plugin>@<marketplace>` instead.

### `The term '/plugin' is not recognized as the name of a cmdlet`

You typed `/plugin ...` at a PowerShell prompt, and `/plugin` is a Claude Code command, not a program. Bash and Zsh report [their own form of this error](#zsh-no-such-file-or-directory-plugin).

Use either of these instead:

* Run `claude`, then type `/plugin` at the Claude Code prompt
* Run `claude plugin install <plugin>@<marketplace>` in PowerShell without starting a session

### `claude: command not found` after `claude plugin ...`

You ran `claude plugin install ...` in your shell, and the shell couldn't find `claude` at all. On Windows the message is `'claude' is not recognized as the name of a cmdlet` or `'claude' is not recognized as an internal or external command`.

The cause isn't the plugin command. Follow [Verify your PATH](/docs/en/troubleshoot-install#verify-your-path), then retry the plugin command.

### `Unknown command` and command spellings that don't exist

You typed a plugin command you saw somewhere and got `Unknown command: /<name>` in a session, or `error: unknown command '<name>'` or `error: unknown option '<flag>'` from the `claude` binary in your shell.

Several command spellings are in use that Claude Code doesn't have. The table below maps each one to the real command. The [plugin commands reference](/docs/en/plugins/cli-reference) lists the subcommands and their flags.

| You typed | What Claude Code says | Use instead |
| :- | :- | :- |
| `claude plugin add <source>` | `error: unknown command 'add'` | `claude plugin marketplace add <source>` to add a marketplace, or `claude plugin install <plugin>@<marketplace>` to install a plugin |
| `claude plugin install <plugin> --project` | `error: unknown option '--project'` | `claude plugin install <plugin>@<marketplace> --scope project` |
| `/install <plugin>` | `Unknown command: /install` | `/plugin install <plugin>@<marketplace>` |
| `/plugin add <source>` | The `/plugin` panel opens on the **Discover** tab | `/plugin marketplace add <source>` |
| `marketplace.anthropic.com` as a source | `Invalid marketplace source format` or `That isn't a marketplace source` | `anthropics/claude-plugins-official` for the official marketplace |

These spellings look wrong but work:

* `claude plugins` is an alias of `claude plugin`
* `claude plugin remove` is an alias of `claude plugin uninstall`
* `/plugins` and `/marketplace` in a session open the same panel as `/plugin`

## Add a marketplace

A marketplace is a catalog you add to Claude Code from a git repository, a URL, or a local path. These entries cover the messages you get when adding one fails or a later refresh fails.

### `Marketplace "claude-plugins-official" not found`

You ran `/plugin install <plugin>@claude-plugins-official` in a session, and Claude Code reported that it has no marketplace by that name.

The official marketplace isn't registered on this machine yet. Claude Code normally registers it on its own the first time you start an interactive terminal session. It hasn't run yet if you've only used Claude Code through the VS Code extension, and it skips or defers that step:

* When a policy blocks the source
* When `CLAUDE_CODE_DISABLE_OFFICIAL_MARKETPLACE_AUTOINSTALL` is set
* After a failed attempt that's waiting to retry

Add it, then retry the install:

```text theme={null}
/plugin marketplace add anthropics/claude-plugins-official
```

When the add works, `/plugin marketplace list` shows the marketplace.

For any other marketplace name in this message, see [`Marketplace "<name>" not found`](#marketplace-not-found).

The same string also appears in the `/plugin` **Errors** tab, the panel's list of load failures, when a plugin listed in your settings names a marketplace you haven't added.

### `Marketplace "<name>" not found`

You ran `/plugin install` in a session and Claude Code reported that it has no marketplace by that name. You can see this message with forms of the command such as these:

* **`/plugin install <plugin>@<name>`**: the install line, often one someone sent you, names a marketplace you haven't added. The rest of this entry covers finding and adding it.
* **`/plugin install <git address>`, such as `owner/repo`**: [type the command](/docs/en/plugins/install#install-from-a-git-address) while Claude is idle, and omit any username from an `https://` address. Before v2.1.337, you saw this message even when you typed the command. For those versions, see [Add a marketplace and install in one command](/docs/en/plugins/install#add-a-marketplace-and-install-in-one-command).
* **`/plugin install <path>`**: name the plugin and [pass the path with `--marketplace`](/docs/en/plugins/install#add-a-marketplace-and-install-in-one-command).

If the name starts with `claudeai-`, the marketplace is hosted on claude.ai, and you add it by name from your shell with `claude plugin marketplace add --claudeai <name>`. See [Add a marketplace from claude.ai](/docs/en/plugins/install#add-from-claude-ai).

For any other name, an install line names a marketplace but doesn't say where the marketplace is hosted, and Claude Code has no index to look a marketplace name up in. Ask whoever sent the line for the marketplace's source, which is a GitHub `owner/repo`, a git URL, or a path. Then [add the marketplace](/docs/en/plugins/install#add-a-marketplace) and run the install line again.

A marketplace someone sends you is third-party, so [review the plugin before you install it](/docs/en/plugins/security#review-a-plugin-before-you-install).

If you already added the marketplace, check the spelling against `/plugin marketplace list`.

### `Invalid marketplace source format`

You ran `/plugin marketplace add <source>`, `claude plugin marketplace add <source>`, or `claude plugin install <plugin> --marketplace <source>`. Claude Code replied `Invalid marketplace source format` or `That isn't a marketplace source`.

Claude Code accepts a source in one of these forms:

* A GitHub `owner/repo` shorthand
* An `https://` or `http://` URL
* A `user@host:path` SSH URL
* A local path starting with `./`, `../`, `/`, or `~`

A bare name such as `claude-plugins-official` matches none of them. Neither does a bare hostname such as `marketplace.anthropic.com`.

Retype the source in one of the accepted forms:

```text theme={null}
/plugin marketplace add anthropics/claude-plugins-official
```

When the add works, `/plugin marketplace list` shows the marketplace.

### `'<source>' is not a valid GitHub owner/repo shorthand`

You passed a source with a slash that isn't `owner/repo`, such as `github.com/owner/repo` or a `gitlab.example.com/group/project` path. Claude Code refused it with this message and a list of accepted forms.

The `owner/repo` shorthand is GitHub-only and has to follow GitHub's naming rules, so a hostname or an extra path segment fails. Pass the source in the form that matches where the marketplace is hosted:

* **A repository on any host**: the full clone URL
* **A hosted `marketplace.json`**: its `https://` URL
* **A local checkout**: `./path` or an absolute path

For example, to add the official marketplace by its clone URL, in a session:

```text theme={null}
/plugin marketplace add https://github.com/anthropics/claude-plugins-official.git
```

When the add works, `/plugin marketplace list` shows the marketplace.

### `Invalid git URL`

You added a marketplace, installed a plugin, or ran an update from a git address, and the command failed with `Invalid git URL` in its message.

Claude Code checks every git address before running git. It refuses an address whose protocol it doesn't support. It also refuses an address that git could read as naming a different server or folder than the one the address shows.

The text after the address names what to change. Rewrite the address as the message says and run the command again.

A refusal that instead says `is blocked by enterprise policy` comes from your organization's settings. See [Marketplace source is blocked by enterprise policy](#marketplace-source-is-blocked-by-enterprise-policy).

### `Path does not exist: <path>`

You passed a local path to `marketplace add`, and nothing exists at that path. A relative path resolves against your current directory.

Check the resolved path in the message. Then run the command from the directory the relative path starts from, or pass an absolute path to the marketplace directory.

Claude Code accepts a directory that contains `.claude-plugin/marketplace.json`, or a path to a `.json` file. A path to any other file fails with `File path must point to a .json file (marketplace.json)`.

### `Marketplace file not found at <path>/.claude-plugin/marketplace.json`

Claude Code cloned or downloaded the marketplace but found no `marketplace.json` at the expected path inside it. The add command reports it as `Failed to add marketplace: Marketplace file not found at ...`.

The default location is `.claude-plugin/marketplace.json` at the repository root, and the [marketplace reference](/docs/en/plugins/marketplace-reference#fields-by-type) lists the accepted locations.

The fix differs for the owner and for everyone else:

* **You own the marketplace**: put the file at that location and re-add the marketplace
* **Someone else hosts it**: ask the owner for the exact source they publish

### `Cannot add marketplace "<name>": Claude Code cannot install plugins from a marketplace with this name`

You added a marketplace, and the [`name`](/docs/en/plugins/marketplace-reference#top-level-fields) in its `marketplace.json` isn't valid as the part after `@` in a [plugin id](/docs/en/plugins/loading#find-where-a-plugin-came-from) such as `my-plugin@my-marketplace`. Claude Code refuses the add and registers nothing.

The rest of the message states the rule for the name. In this example, `_internal` breaks the rule by starting with `_`:

```text theme={null}
Cannot add marketplace "_internal": Claude Code cannot install plugins from a marketplace with this name. Each part of a plugin id (plugin@marketplace) may use only the letters a-z and A-Z, digits, ".", "_" and "-", and must start with a letter or digit. The name is set by "name" in the marketplace's marketplace.json; ask its maintainer to change it.
```

Give the marketplace a name that fits that rule, then add it again:

* **You own the marketplace**: change `name` in `marketplace.json`, for example to `internal-tools`
* **Someone else hosts it**: ask the owner to change the name

Before v2.1.295, Claude Code reported the add in this example as successful.

### `Cannot add marketplace "<name>": Claude Code reserves this name and cannot register a marketplace under it`

You added a marketplace, and the [`name`](/docs/en/plugins/marketplace-reference#top-level-fields) in its `marketplace.json` is one of the member names that every JavaScript object has, such as `constructor`, `toString`, or `valueOf`. Claude Code reserves those names, so it refuses the add and registers nothing. [Reserved names](/docs/en/plugins/marketplace-reference#reserved-names) lists them.

In this example, the marketplace is named `constructor`:

```text theme={null}
Cannot add marketplace "constructor": Claude Code reserves this name and cannot register a marketplace under it. The name is set by "name" in the marketplace's marketplace.json; ask its maintainer to change it.
```

If a settings file declares the marketplace under [`extraKnownMarketplaces`](/docs/en/settings-reference#extraknownmarketplaces), Claude Code's attempt to add it at startup fails the same way, and the message appears on the **Errors** tab in `/plugin`.

Give the marketplace another name, then add it again:

* **You own the marketplace**: change `name` in `marketplace.json`
* **Someone else hosts it**: ask the owner to change the name

Before v2.1.296, adding such a marketplace failed with an internal error in place of this message.

### `SSH authentication failed` or `HTTPS authentication failed`

You added or updated a marketplace from a git repository, and the clone failed with `Failed to clone marketplace repository:` followed by one of these lines.

First check the repository itself: a misspelled `owner/repo`, a repository that doesn't exist, or a private repository you can't see also ends in this message. Open the repository URL in your browser, or run `git ls-remote <url>` in your terminal, to confirm it exists and you have access.

If the repository is right, the cause is credentials. Claude Code turns off git's prompts and askpass programs, including one set in `GIT_ASKPASS`, and runs SSH in batch mode. When git needs to prompt, the clone's error includes `fatal: Cannot prompt because user interactivity has been disabled`, `terminal prompts disabled`, or `fatal: unable to get password from user`. Only credentials git can get without a prompt or askpass program succeed:

* **SSH**: `ssh -T git@<host>` must succeed without prompting for a passphrase, and the host must already be in `known_hosts`
* **HTTPS**: your credential helper must hold a token for the host. For GitHub, run `gh auth login` and `gh auth setup-git`. For another host, store a personal access token in your git credential helper. To test, unset `GIT_ASKPASS` in your terminal and run `git -c core.askPass= ls-remote <url>`.

Once the check for your protocol succeeds without a prompt, run the add or update again.

By default, Claude Code clones a GitHub `owner/repo` marketplace over SSH when an SSH key for GitHub looks configured, and falls back to HTTPS when the clone fails. To skip the SSH attempt, set `CLAUDE_CODE_PLUGIN_PREFER_HTTPS=1`.

If a plugin clone fails with `The retry over SSH failed too`, also make these checks, then run `claude plugin install` in your shell again:

* Check that this machine can reach `github.com`.
* Check that the repository and `ref` in the plugin's marketplace entry exist. If either is missing, ask the marketplace's owner to fix the entry, then [refresh the catalog](#the-message-ends-with-a-refresh-hint) before you retry.

### `Fetching the marketplace from GitHub failed on both attempts`

If you add or update a marketplace and see this message, the full output shows two errors, labeled `SSH` and `HTTPS`. If you've added an SSH key to your GitHub account, fix the SSH error. Otherwise, fix the HTTPS error. If the clone failed on credentials, see [the SSH and HTTPS authentication errors](#ssh-authentication-failed-or-https-authentication-failed).

### `SSH host key is not in your known_hosts file`

You added a marketplace over SSH from a host you've never connected to, and the clone failed with this line and a `ssh -T git@<host>` hint. For a host whose key changed, the message is `SSH host key has changed` with a `ssh-keygen -R <host>` hint instead.

Claude Code clones with `StrictHostKeyChecking=yes`, so it refuses a host whose key you haven't accepted yet rather than accepting the key automatically. Connect once from your terminal to accept the fingerprint, then retry:

```shell theme={null}
ssh -T git@github.com
```

For a public repository, add the marketplace by its `https://` URL instead to avoid SSH entirely.

### `Command 'git' not found or is in an unsafe location`

On Windows, you added a marketplace and Claude Code reported `Failed to clone marketplace repository: Command 'git' not found or is in an unsafe location (current directory)`.

Claude Code looks for `git` on your `PATH` and refuses to run one found only in the current directory. To fix it, install Git and retry:

1. Install Git for Windows so that `git` is on your `PATH`.
2. Open a new terminal so the updated `PATH` applies.
3. Confirm `git --version` prints a version.
4. Run the `marketplace add` command again.

### `Git clone timed out after 120s`

You added or updated a marketplace, and it failed with `Git clone timed out after 120s`, followed by a hint to set `CLAUDE_CODE_PLUGIN_GIT_TIMEOUT_MS`.

Cloning a marketplace, and re-cloning one to update it, gets 120 seconds by default. For a large repository or a slow connection, raise the limit. The value is in milliseconds:

> [tab] Bash or Zsh
>
> ```bash theme={null}
> export CLAUDE_CODE_PLUGIN_GIT_TIMEOUT_MS=300000
> ```

> [tab] PowerShell
>
> ```powershell theme={null}
> $env:CLAUDE_CODE_PLUGIN_GIT_TIMEOUT_MS = "300000"
> ```

Then retry in the same shell.

If the repository is a monorepo, limit the checkout to the directories you name with `claude plugin marketplace add <source> --sparse <paths>`.

If the repository has large git submodules, update Claude Code. On v2.1.295 and later, Claude Code fetches only the [submodules that hold plugin files](/docs/en/plugins/marketplace-reference#git-submodules-in-the-marketplace-repository). Earlier versions fetch every submodule, which can use up the 120 seconds on its own.

### Marketplace updates keep failing offline

You work in an environment where the marketplace's git host is unreachable, and every session repeats a failed refresh in the background. Your existing checkout of the marketplace stays in place.

Each session, for a marketplace with [auto-update on](/docs/en/plugins/loading#which-marketplaces-and-plugins-auto-update), Claude Code checks the marketplace's git host for new commits in the background. When that check can't reach the host, it tries to clone the marketplace again, and offline that clone fails too.

Set this variable to skip the re-clone attempt and keep using the existing checkout when the check can't reach the host:

> [tab] Bash or Zsh
>
> ```bash theme={null}
> export CLAUDE_CODE_PLUGIN_KEEP_MARKETPLACE_ON_FAILURE=1
> ```

> [tab] PowerShell
>
> ```powershell theme={null}
> $env:CLAUDE_CODE_PLUGIN_KEEP_MARKETPLACE_ON_FAILURE = "1"
> ```

With the variable set, Claude Code skips the re-clone only for a checkout that already contains `.claude-plugin/marketplace.json`. A marketplace that was never cloned or whose clone stopped partway still gets the clone attempt, so add it once while online.

For a fully offline deployment, pre-populate the plugins directory at image build time with `CLAUDE_CODE_PLUGIN_SEED_DIR` instead, following [Seed containers and CI](/docs/en/plugins/org#seed-containers-and-ci).

### Marketplace add fails on a GitHub Enterprise Server host

You added a marketplace from a GitHub Enterprise Server (GHES) URL and got a policy error, or you added it from claude.ai and got a GitHub access error.

Both cases are on the GHES page:

* [A policy error](/docs/en/github-enterprise-server#marketplace-add-fails-with-a-policy-error) means your organization restricted marketplace sources and an admin needs to add a `hostPattern` for the host
* [A GitHub access error on claude.ai](/docs/en/github-enterprise-server#marketplace-add-on-claude-ai-fails-with-a-github-access-error) means your own GitHub Enterprise account isn't connected yet

## Install a plugin

You added a marketplace and ran an install, and the install stopped with a message instead of installing anything. These entries cover those messages. They also cover the related messages that appear later in the `/plugin` **Errors** tab, or as an empty **Discover** tab, when a plugin or its marketplace can't be found, read, or trusted.

### `Plugin "<name>" not found in marketplace "<marketplace>"`

You ran `/plugin install <name>@<marketplace>` or `claude plugin install <name>@<marketplace>`, and the plugin name isn't in the copy of that marketplace's catalog on your machine.

You can also see this message when you haven't added the marketplace. If the message says so, follow the step it gives. Otherwise, if `claude plugin marketplace update <marketplace>` in your shell prints `Marketplace '<marketplace>' not found`, [add the marketplace](/docs/en/plugins/install#add-a-marketplace) first.

#### `not found in marketplace` with a refresh hint

The hint reads `Your local copy may be out of date — try claude plugin marketplace update <marketplace>` or `The marketplace couldn't be refreshed (...)`. Claude Code didn't refresh the marketplace before the lookup, such as when you're offline, so your copy of the catalog may be stale. Refresh with the marketplace's name, then install again:

```text theme={null}
/plugin marketplace update <marketplace>
```

In a terminal, `claude plugin marketplace update` prints `Updated marketplace: <name>`, and `/plugin marketplace update` shows `✔ Updated 1 marketplace`. If the retried install prints the same message, check the name as [`not found in marketplace` with no hint](#the-message-has-no-hint) describes. [When Claude Code refreshes a marketplace before an install](/docs/en/plugins/loading#when-claude-code-refreshes-a-marketplace-before-an-install) lists the other cases where the refresh doesn't run.

#### `not found in marketplace` with no hint

The name is the likeliest problem. Open `/plugin`, go to **Discover**, and copy the name from the list.

Before v2.1.232, Claude Code refreshed the named marketplace only after the lookup missed, and only when auto-update was on for it.

### `Plugin "<name>" not found in any marketplace`

You ran `/plugin install <name>` with no `@marketplace`, and no registered marketplace has that plugin. `claude plugin install <name>` reports `Plugin "<name>" not found in any configured marketplace`.

Without a marketplace name, `claude plugin install` searches the catalogs it already has and doesn't refresh them first, and `/plugin install` refreshes only marketplaces that have auto-update on. Name the marketplace, and Claude Code refreshes it before looking the plugin up:

```text theme={null}
/plugin install <name>@<marketplace>
```

If you don't know which marketplace lists the plugin, run `/plugin marketplace list` for the marketplaces you have, and browse **Discover** in `/plugin` for the plugin name.

### `Plugin '<name>@<marketplace>' is already installed globally`

You ran `/plugin install` for a plugin that's already installed at user scope or by managed settings, and Claude Code refused with this message. If you typed the plugin name without `@<marketplace>`, the message omits `globally`.

The plugin is already available in every project, so there's nothing to add. To change its [scope](/docs/en/plugins/install), enable or disable it, or configure it, open `/plugin` and go to **Installed**.

A plugin installed only at project or local scope doesn't trigger this message. Claude Code lets you install it at user scope as well, so it's available in other projects.

`claude plugin install` in your shell prints a different message. For a plugin already installed at the target scope, it prints `Plugin "<name>@<marketplace>" is already installed (scope: user)` and exits 0. If its cache directory is missing, the same command re-downloads it.

### `"<plugin>" was not installed: it would share its folder with "<other>"`

You installed a plugin through `claude plugin install`, `/plugin`, or an install suggestion in a session, and Claude Code refused it with this line, or with `would share its saved data with`.

The refused plugin's id and an installed plugin's id map to the same folder on disk: they are the same once `.` and `@` are written as `-`. On macOS and Windows, ids that differ only in capitals map to the same folder too. Installing both would put one plugin's files in the other's folder, so Claude Code refuses and the installed plugin keeps its files.

The message names the way out:

* **The other plugin is installed**: the message says `Only one of the two can be installed.` and names the `claude plugin uninstall` command, or the uninstall step in `/plugin`, that removes the other plugin. Run it, then install again. For what the uninstall removes, see [What an uninstall deletes and keeps](/docs/en/plugins/cli-reference#what-an-uninstall-deletes-and-keeps).
* **Both ids arrive in one install**, such as a plugin and a dependency it needs: no install order helps. Only a maintainer of the marketplace that lists the two plugins can fix it, by renaming one of them. When the two come from different marketplaces, a maintainer of either one can.

### `This plugin uses a source type your Claude Code version does not support`

You installed a plugin whose marketplace entry uses a source type this version of Claude Code can't fetch, and Claude Code stopped with this message and `Update Claude Code and try again.`

Update Claude Code, then retry the install. Source types are on the [marketplace reference](/docs/en/plugins/marketplace-reference#plugin-sources).

### `Plugin archive integrity check failed`

You installed a plugin that's distributed as a zip archive, and Claude Code refused it with this line and `The archive was not installed.`

The plugin's marketplace entry uses an [`archive` source](/docs/en/plugins/marketplace-reference#archive-plugin-source) with a `sha256` pin, and the digest of the downloaded file doesn't match the pin. Claude Code refuses the install, so nothing changes in the plugin cache. The mismatch has three possible causes:

* The file at the URL changed after the author computed the pin
* The author entered the wrong digest in the marketplace entry
* The URL serves a different file than the author pinned

The full message looks like this:

```text theme={null}
Plugin archive integrity check failed for https://artifacts.example.com/claude-plugins/my-plugin.zip: expected sha256 6bfa50e3d2e00c052b46abe51fff89346ac803e45771f76dcf6df1ab74cca5e1, got ac52220c0914ef8ca6a602e4a7362f88d30fb021110f72a6d15b68c3fe7df2b7. The archive was not installed. Verify the sha256 in the marketplace entry, or that the URL serves the intended file.
```

The fix differs for the publisher and the installer:

* **You publish the plugin**: confirm the URL serves the file you intended, then recompute its digest and update the `sha256` value in the marketplace entry. Use `shasum -a 256 my-plugin.zip`, or `Get-FileHash -Algorithm SHA256 my-plugin.zip` in PowerShell
* **You install the plugin**: run `/plugin marketplace update <name>` in a session to refresh the catalog in case the entry was corrected, then retry the install. If the digests still disagree after the refresh, ask the marketplace owner which file they pinned before installing

### `An npm plugin source must name a registry package`

A plugin whose marketplace entry uses an [`npm` source](/docs/en/plugins/marketplace-reference#npm-plugin-source) failed to install, update, or load, and the message includes this sentence. Claude Code checked the entry's `package` value before fetching anything and refused it. The message names the value and the reason:

```text theme={null}
"github:acme/formatter" was not installed: it is not an http or https link. An npm plugin source must name a registry package (name or name@version) or link to a tarball file. For a plugin in a git repository, use a "github", "url" or "git-subdir" source.
```

The marketplace's owner has to change the entry:

* **If that's you**: change `package` to a value the [npm plugin source reference](/docs/en/plugins/marketplace-reference#npm-plugin-source) accepts, or switch the entry to a `github`, `url`, or `git-subdir` source
* **If it isn't you**: report the message to the marketplace owner

### `Marketplace "<name>" is registered from an untrusted source`

A marketplace you added earlier stopped loading, and so did its plugins. Running `claude plugin marketplace update <name>` in your shell prints this line.

The marketplace is registered under a name that is [reserved for official Anthropic marketplaces](/docs/en/plugins/marketplace-reference#reserved-names), but its registered source isn't an `anthropics` GitHub repository. Reserved names are re-checked every time a marketplace loads or refreshes, so the marketplace and the plugins installed from it stop loading.

The full message names the reserved name and the fix:

```text theme={null}
Marketplace "claude-community" is registered from an untrusted source: The name 'claude-community' is reserved for official Anthropic marketplaces. Only repositories from 'github.com/anthropics/' can use this name. To fix it, remove the marketplace and re-add it from the official source.
```

For a source other than GitHub or Git, such as a local directory, the reserved-name sentence ends with `can only be used with GitHub sources from the 'anthropics' organization`.

The fix differs for users and publishers:

* **You use the marketplace**: in your shell, run `claude plugin marketplace remove <name>`, then add the marketplace again from the official `github.com/anthropics` repository
* **You publish a third-party marketplace that used the name before it became reserved**: rename it and ask users to re-add it from your source

`claude plugin marketplace add` runs the same check, and refuses a reserved name with `Failed to add marketplace:` followed by the same reserved-name sentence.

Before v2.1.205, Claude Code checked the name only when you added the marketplace, so an entry registered before its name became reserved kept loading.

### `Marketplace "<name>" is added but ignored`

The marketplace has an entry in `~/.claude/plugins/known_marketplaces.json`, but the entry failed a check Claude Code runs every time it reads that file, so the marketplace and the plugins installed from it stop loading. In your shell, `claude plugin list` reports each affected plugin with a line that names the reason and the fix:

```text theme={null}
Marketplace team-tools is added but ignored. Its location is on a network drive, has "." or ".." in its path, or couldn't be checked. Re-add the marketplace (one added from a folder or file must be re-added from a copy on this computer), or, to trust a folder on a network drive, declare it under extraKnownMarketplaces in user or managed settings.
```

In a session, the `/plugin` **Errors** tab puts the marketplace name in quotation marks, ends the line after the reason, and shows the fix on the line under it.

The sentence after `is added but ignored` names the check the entry failed:

* `Its location is on a network drive, has "." or ".." in its path, or couldn't be checked`, or the same sentence about `The folder or file it was added from`: the marketplace's directory, or the local path it was added from, is on a network location, has a `.` or `..` segment in its path, or couldn't be checked
* `Its git URL can't be used: <reason>` or `Its URL can't be read as an https:// or http:// address`: the entry's recorded source URL is one Claude Code refuses to clone or fetch from
* `Its source doesn't match its extraKnownMarketplaces entry in user or managed settings`: the entry doesn't match the [`extraKnownMarketplaces`](/docs/en/settings-reference#extraknownmarketplaces) declaration of the same name

When `(see the debug log)` follows `is added but ignored` in place of a reason, Claude Code refuses the marketplace's name, such as [another spelling of a reserved name](/docs/en/errors#marketplace-name-is-another-spelling-of-a-reserved-name). The [debug log](/docs/en/debug-your-config) names the entry.

**What to do:**

* Follow the fix in the message. In your shell, run `claude plugin marketplace remove <name>`, then add the marketplace again from a supported source or a local path and reinstall its plugins, which the remove command uninstalls
* To keep a marketplace on a network location, declare it under [`extraKnownMarketplaces`](/docs/en/settings-reference#extraknownmarketplaces) in your user or managed settings; a declaration in a repository's `.claude/settings.json` or `.claude/settings.local.json` doesn't count
* For a source that differs from its settings declaration, re-add the marketplace from the declared source or change the declaration. `claude plugin marketplace add` refuses the same mismatch; see [the matching `Cannot add marketplace` entry](#cannot-add-marketplace-source-doesnt-match)
* For a refused name, remove the marketplace, using the command after `Remove it:` when the line gives one; adding it again under the same name is refused again

Before v2.1.286, whatever the reason, `claude plugin list` reported such a marketplace as `Marketplace <name> not found`, and the `/plugin` **Errors** tab reported it as `Marketplace "<name>" is registered but was refused (see the debug log)`. The reason appeared only in the debug log. In v2.1.286, the reason and fix sentences used different wording, such as `Its recorded location is network-shaped or unclassifiable (never probed)`.

### `Marketplace "<name>", which managed settings declare, stands from another source and cannot be taken back while its declared source is unreachable`

Claude Code hasn't replaced your marketplace with the one your organization declares, because it couldn't reach the declared source.

To let Claude Code replace your marketplace, restore your access to the declared source, then start a new interactive session. If you don't know what the declared source is, ask your administrator.

### `The list of installed plugins (installed_plugins.json) could not be read, so marketplace "<name>", which managed settings declare, cannot be taken back from another source`

Before Claude Code replaces your marketplace with the one your organization declares, it reads [`installed_plugins.json`](/docs/en/plugins/loading#find-plugins-on-disk), and that read failed.

Run `claude plugin list` in your shell. If it reports [a record that this version of Claude Code can't read](#installed-plugins-json-holds-a-record-this-version-cannot-read), follow that entry's steps. Otherwise, make `~/.claude/plugins/installed_plugins.json` readable again, for example by fixing its JSON or restoring it from your own backup. After either fix, start a new interactive session so Claude Code can replace your marketplace.

### `Plugin <name> has a corrupt manifest file` or `has an invalid manifest file`

Claude Code fetched the plugin, then failed to read its `.claude-plugin/plugin.json`. In the shell, the `<name>` in this line can be a temporary directory name; the `Failed to install plugin "<name>@<marketplace>"` prefix carries the plugin's real name. The wording says which check failed:

* **`corrupt manifest file`, followed by `JSON parse error:`**: the file isn't valid JSON
* **`invalid manifest file`, followed by `Validation errors:`**: the file parses but fails the schema, such as `name: Invalid input` for a missing required field

`claude plugin install` reports either as `Failed to install plugin "<name>@<marketplace>":` and exits with code 1.

The plugin's author has to fix the file, and the plugin can't be installed until then:

* **If that's you**: run `claude plugin validate <plugin-directory>` in your shell to see the same error with the offending path, then fix the file
* **If it isn't you**: report the message to the marketplace owner

### `Plugin directory not found at path: <path>`

The **Errors** tab in `/plugin` shows this for an enabled plugin that its marketplace lists by a relative path, such as `./plugins/my-plugin`, when no directory exists at that path inside the marketplace. If you maintain the marketplace, correct the entry's `source` path or restore the folder. Otherwise, report the message to the marketplace owner.

`Marketplace directory not found at path: <path>` means the marketplace's own directory is missing instead. For a marketplace you added from a local path, that directory moved or was deleted. Restore it, or remove the marketplace and add it again from its new location.

### `No plugins yet` or `No marketplaces configured`

You opened `/plugin` and the **Discover** tab is empty, or `claude plugin marketplace list` printed `No marketplaces configured`.

No marketplace is registered, so there's no catalog to show. In a session, add the official marketplace, `anthropics/claude-plugins-official`:

```text theme={null}
/plugin marketplace add anthropics/claude-plugins-official
```

When the add works, **Discover** lists the marketplace's plugins.

### `Marketplace "<name>" is already added from a different source`

You named a new marketplace source with [`--marketplace <source>` on the install command](/docs/en/plugins/install#add-a-marketplace-and-install-in-one-command), in a session or from your shell. The catalog Claude Code fetched from that source has the same name as a marketplace you already added from a different source. Claude Code keeps the existing marketplace instead of replacing it, and the plugin isn't installed.

The full message looks like this:

```text theme={null}
Marketplace "acme-tools" is already added from a different source (github:acme/plugins). To use this source instead, remove that marketplace first with /plugin marketplace remove acme-tools.
```

Choose which source you want:

* **The marketplace you already added**: install from it by name with `/plugin install <plugin>@<name>`
* **The new source**: run `/plugin marketplace remove <name>`, then retry the install

### `Cannot add marketplace "<name>": its source doesn't match its extraKnownMarketplaces entry in user or managed settings`

You added a marketplace, and the `name` in its `marketplace.json` already has an [`extraKnownMarketplaces`](/docs/en/settings-reference#extraknownmarketplaces) entry in your user settings or managed settings. The source you gave differs from the one that entry lists, so Claude Code refuses the add and registers nothing.

Two sources match when they have the same type and the same value in every field. An entry that sets a `ref` you didn't pass counts as different. A `github` entry also counts as different when you gave the repository as an `https://github.com/` URL, because Claude Code records that URL as a [`git` source](/docs/en/plugins/marketplace-reference#marketplace-sources). Do one of these:

* **Use the declared source**: Claude Code [registers marketplaces declared in settings](/docs/en/settings-reference#extraknownmarketplaces) on its own, so first run `/plugin marketplace list` in a session. If the list shows the name, the marketplace is already registered and there's nothing to add.

  If the list doesn't show it, add it with the source typed the way the entry writes it. For an entry whose `source` object is `{ "source": "github", "repo": "acme-corp/claude-plugins", "ref": "v1.2.0" }`, run this:

  ```text theme={null}
  /plugin marketplace add acme-corp/claude-plugins#v1.2.0
  ```

* **Use the new source**: edit or remove the `extraKnownMarketplaces` entry, then add the marketplace again. If managed settings declare it, ask your administrator

Before v2.1.287, the message read `Cannot add marketplace "<name>": its network source differs from the one declared for it in settings (kind, target, or a fetch-shaping field such as headers / ref / path / sparsePaths)`.

### `SSH not configured, cloning via HTTPS`

If the command you ran succeeded, ignore this notice. If it failed on a private repository, [set up a git credential helper](#ssh-authentication-failed-or-https-authentication-failed) that stores a token for `https://github.com`.

If you later see an SSH error when you install or update a plugin, such as from `/plugin`, set `CLAUDE_CODE_PLUGIN_PREFER_HTTPS=1` in the shell you start Claude Code from.

### `Couldn't install: <plugin> (<reason>)` or `Failed to install: <plugin> (<reason>)`

You selected plugins to install in the `/plugin` menu, none of them installed, and the menu closed with this summary of what failed.

Some reasons, such as git's output after a failed clone, show only their first line. When such a reason was shortened, the summary ends with `Installing a plugin from its details (Enter) in /plugin shows its full error.`

What to do depends on whether the summary shortened the reason:

* Fix what the reason in parentheses names
* When the reason was shortened, run `/plugin`, select the plugin on the **Discover** tab, and press **Enter** to install it from its details. If the install fails there, the details view shows the whole error

### `Could not move the new copy of this plugin version into <path>`

When you install a plugin, Claude Code downloads a fresh copy of its files and moves it into that version's folder in the [plugin cache](/docs/en/plugins/loading#find-plugins-on-disk). This message means the move failed, usually because another program was using the folder while the install ran. The file-system code appears in parentheses:

```text theme={null}
Could not move the new copy of this plugin version into /home/user/.claude/plugins/cache/acme-tools/formatter/1.2.0: the new copy or the version folder stayed busy while the install ran (ENOTEMPTY) — usually a scanner still reading the freshly downloaded files, another program using that folder, or another process re-creating it. The previously installed copy was moved back. Run the install again once other Claude Code sessions or programs using that folder have finished.
```

The message says what happened to the copy that was installed before, which tells you whether the plugin still works:

* `The previously installed copy was moved back`: the version you had is still installed
* `had to be removed first`, `was not moved back`, or `could not be moved back`: that plugin version isn't installed until an install succeeds
* No such sentence: there was no earlier copy, so the version isn't installed yet

On Windows, when another program holds the installed copy itself, the message instead says that copy `could not be replaced` and that `It was not replaced and the new copy was discarded`, so the version you had is still installed.

A `Left on disk` list names set-aside folders inside the cache. A later install of that version or a plugin cache cleanup removes them, so you don't need to delete them.

To fix the install:

* Close other Claude Code sessions, editors, and terminals that are using the plugin's folder under `~/.claude/plugins/cache`, then run the install again
* When the message says to check the plugin cache folder's permissions, restore your write permission on the folder it names and free disk space, then run the install again

### Dependency errors

A plugin that declares dependencies can fail to install, or install and stay disabled, when a dependency can't be satisfied. Most messages reach you at install time or at load time:

* **During install**: the refusal comes back as the install's error message
* **When the plugin loads**: the `/plugin` **Errors** tab shows the problem

The table lists common messages and their fixes. It quotes load-time messages as `claude plugin list` prints them. To declare dependencies as an author, see [Plugin dependencies](/docs/en/plugins/dependencies).

| Message | Meaning | How to resolve |
| :- | :- | :- |
| `Dependency "<dep>" is not installed` | A declared dependency isn't installed. | Install it in your shell with `claude plugin install <dep>@<marketplace>`, or uninstall the plugin. If the dependency's marketplace isn't registered yet, add it and run `/reload-plugins` in your session, which installs that dependency if it can be resolved. |
| `"<name>@synced" is loaded from your claude.ai account but meets a marketplace dependency only for other claude.ai plugins`, inside the `is not installed` message | The dependency names a marketplace, and a plugin of that name is loaded from your claude.ai account. The plugin that declares the dependency doesn't load from claude.ai, so the claude.ai plugin doesn't meet it. | In your shell, run `claude plugin install <dep>@<marketplace>` to install the dependency from its marketplace. The marketplace copy then loads instead of the claude.ai one. |
| `Dependency "<dep>" is disabled` | The dependency is installed but turned off. | Enable the dependency, or uninstall the plugin that needs it. |
| `Requires "<dep>" <range>, installed <version>` | The installed dependency's version is outside the plugin's declared range. | Update the dependency to a version in the range, or uninstall the plugin. |
| `<Plugin or Dependency> "<name>" has conflicting version requirements` | No version satisfies every range that pins it. The message lists the ranges. | Uninstall or update one of the conflicting plugins, or ask the upstream author to widen its constraint. |
| `... has version requirements too complex to intersect` or `has an invalid version requirement` | A range isn't valid semver, or the combined ranges can't be intersected. | Fix the invalid range or simplify long `\|\|` chains. |
| `... has no git tag satisfying <range>` | The dependency's repository has no `<name>--v*` tag in the range. | Check that the upstream tags releases with that convention, or relax the range. |
| `Dependency "<dep>" (required by <plugin>) is in marketplace "<marketplace>", which is not in the allowlist` | The dependency is in a different marketplace, and cross-marketplace resolution is off by default. | Install the dependency yourself at the same scope, in your shell with `claude plugin install <dep>@<marketplace>` plus the `--scope` you're installing the plugin at, then retry. |
| `... still unresolved: <names>` | The named dependencies aren't met. | Run `claude plugin list` in your shell and match each error to a row in this table. |
| `Dependencies are not installed while non-essential traffic is turned off.`, after the `still unresolved` list | [`CLAUDE_CODE_DISABLE_NONESSENTIAL_TRAFFIC`](/docs/en/env-vars#variables) is set, so the plugin update installed no dependencies. | In your shell, install each listed dependency with `claude plugin install <dep>@<marketplace>`. |

To see these programmatically, run `claude plugin list --json` in your shell. Plugins with problems carry an `errors` field with the messages and an `errorDetails` field with a `type` for each: the first three rows are `dependency-unsatisfied` and the fourth is `dependency-version-unsatisfied`.

## Plugin installed but not working

The install succeeded, but the plugin's skills, hooks, or servers aren't doing anything. Start with [Plugin doesn't appear or its skills don't show up](#plugin-doesnt-appear-or-its-skills-dont-show-up), which tells you where Claude Code reports what it loaded, then match the message.

### Plugin doesn't appear or its skills don't show up

You installed a plugin and typed `/` expecting its skills, or asked Claude to use it, and nothing happened.

Check the plugin's state before changing anything:

**1. Confirm the plugin is installed and enabled**

Run `/plugin` and open **Installed**. Confirm the plugin is listed and enabled. `claude plugin list` in your shell prints the same list with each plugin's version, scope, and `Status: ✔ enabled`.

**2. Read the Errors tab**

Open the **Errors** tab in the same panel. Each entry pairs a message with a guidance line. Most messages in the rest of this section come from that tab.

**3. Reload if you installed during this session**

If the plugin is installed and error-free but you installed it during this session, run `/reload-plugins`. It prints `Reloaded:` with counts of plugins, skills, agents, hooks, and servers. When something failed it adds `N errors during load. Run /plugin for details.`

If the plugin loads with no error and its skills still don't appear, the next step differs for your own plugin and for someone else's:

* **A plugin you're building**: see [Plugin loads but its skills are missing](#plugin-loads-but-its-skills-are-missing)
* **A plugin someone else published**: open **Installed** in `/plugin` and open the plugin's details pane, which lists what the plugin contains. A plugin that lists no skills there has none to offer when you type `/`

### `Run /reload-plugins to apply.`

The install summary in `/plugin` ended with `Run /reload-plugins to apply.` instead of `Plugin is now active.` A `Plugins changed. Run /reload-plugins to activate.` notice can appear at the same time.

The `/plugin` panel closes and Claude Code runs `/reload-plugins` for you, or queues it until the response that's streaming finishes.

Read what that reload prints:

* **`Reloaded:` with counts of plugins, skills, agents, hooks, and servers**: the plugin is now active. When something failed to load, the line adds `N errors during load. Run /plugin for details.`
* **`This reload changes MCP tools (...) — your next message will re-read the whole conversation instead of using the cache. Run /reload-plugins --force to apply.`**: the reload would add or remove a plugin MCP server, or the `LSP` tool, and invalidate your prompt cache. For the LSP case the line starts `This reload adds the LSP tool` or `This reload removes the LSP tool`. Run it with `--force` to activate the plugin anyway, or start a new session

Before v2.1.268, an install that didn't activate during the install stayed pending until you ran `/reload-plugins` yourself.

Before v2.1.246, the skills count in that summary included only a plugin's `commands/` entries, so a reload could load a plugin's `SKILL.md` skills and still report `0 skills`.

### A plugin doesn't update in the desktop app

If a plugin you installed from a marketplace stays at an old version in the desktop app and isn't [on your claude.ai account](/docs/en/plugins/loading#synced-plugins), update it from a terminal:

1. Open a terminal in the session's folder. For an [SSH session](/docs/en/desktop-ssh), open that terminal on the SSH host and another on your computer, since the plugin can be on either.
2. In each terminal, [install Claude Code](/docs/en/setup#install-claude-code) if the machine has no `claude` command. Run `claude plugin list` to find the plugin's name and scopes.
3. In each terminal whose list shows the plugin, update it once for each scope, as in `claude plugin update formatter@my-marketplace --scope project`
4. Start a new session in the desktop app to load the new version

For automatic updates in [local sessions](/docs/en/desktop#environment-configuration), check [which marketplaces and plugins auto-update](/docs/en/plugins/loading#which-marketplaces-and-plugins-auto-update). Settings errors stop auto-update in those sessions, so run [`claude doctor`](/docs/en/debug-your-config#check-resolved-settings) in a terminal in the session's folder to find them. After changing auto-update or settings, quit and reopen the desktop app.

### `The packages it lists are not installed` or `were not installed, because ...`

`/plugin` and `claude plugin list` show one of these notes on a plugin whose dependency install left no `node_modules` directory. The plugin loads, but the parts that need the missing packages may not work.

* **`are not installed`**: the install can run for this plugin but didn't finish, for example because it failed or timed out. To retry the install, run the `claude plugin update` command that the note gives, in your shell, or update the plugin from `/plugin`

  ```shell theme={null}
  claude plugin update formatter@my-marketplace
  ```

  If the retry fails, the output gives the cause. While `CLAUDE_CODE_DISABLE_NONESSENTIAL_TRAFFIC` is set, `claude plugin update` and `/plugin` skip the retry and report that the plugin is at its latest version.

* **`were not installed, because ...`**: the install can't run for this plugin, and the note names the reason, such as a Yarn, pnpm, or `bun.lockb` lockfile, or a lockfile whose package manager isn't installed on this computer. Updating the plugin doesn't install the packages while that reason stands. If the reason is the lockfile, the plugin's author has to replace it. If it's a missing package manager, install it, then update the plugin

### `Plugin "<name>" not cached at <path>`

If you see this line in the `/plugin` **Errors** tab, Claude Code found no usable copy of the plugin, for example because you cleared the plugin cache. Before v2.1.323, the line could also appear for a plugin that only a repository's settings enable and you haven't installed.

Install the plugin from your shell. If you opened a repository whose `.claude/settings.json` enables the plugin, run this from the project with the plugin's key from `enabledPlugins`, as [Enabled in project settings but not installed](/docs/en/plugins/loading#enabled-in-project-settings-but-not-installed) describes:

```shell theme={null}
claude plugin install <name>@<marketplace> --scope project
```

Otherwise, run this, which re-downloads a plugin whose install directory is missing even though its record exists:

```shell theme={null}
claude plugin install <name>@<marketplace>
```

Then run `/reload-plugins` in your session. The **Errors** tab entry disappears and the plugin is listed under **Installed**.

### `installed_plugins.json holds a record under "<id>" that this version of Claude Code cannot read`

The message surfaces in these forms:

* **`claude plugin list`**: prints it as a `Note:`
* **`claude plugin install`, `uninstall`, and `update`**: refuse with `Plugin "<name>" was not installed:`, `Plugin "<name>" was not uninstalled:`, or `Plugin "<name>" was not updated:`, followed by the same text
* **`--json` on any of those three commands**: the result line carries the same `message` and `failureCode: "install_records_unreadable"`
* **Several such records**: the message reads `holds records under`
* **The whole file declares a format this version doesn't know**: the message reads `installed_plugins.json is in a format (version <N>) that this version of Claude Code does not know` instead

The named record in `installed_plugins.json` is valid JSON under a valid plugin id, but its fields don't parse for this version. Most likely another version of Claude Code wrote it, perhaps a newer one.

While the record is there, this version doesn't rewrite the file, so the record isn't lost.

Take the message's options in order:

1. Update Claude Code with `claude update`.
2. If you can't update, uninstall the named plugin with the version of Claude Code that wrote the record.
3. If neither helps, delete the record from `installed_plugins.json` by hand, then restart Claude Code or run `/reload-plugins`.

### `installed_plugins.json could not be read and was rebuilt`

`claude plugin list` prints this note, with the path of a kept file named `installed_plugins.unreadable.<date>.<hash>.kept`, for as long as that file sits beside `installed_plugins.json`.

An `installed_plugins.json` that isn't valid JSON, or isn't a list of plugins, can't say what you installed.

Open the `.kept` file to see what the old file recorded, and reinstall the plugins you're missing. Claude Code never reads the file back, and the file ages out on the [`cleanupPeriodDays`](/docs/en/settings-reference#cleanupperioddays) schedule.

### `install records under names that no version of Claude Code can use were removed from installed_plugins.json`

`claude plugin list` prints this note, with the path of a copy named `installed_plugins.set-aside.<date>.<hash>.json`, for as long as that copy sits beside `installed_plugins.json`. The note ends `Nothing needs doing about these copies.`

A record in `installed_plugins.json` sat under a key that isn't a valid plugin id, so no version of Claude Code can use it. The rest of the file loads normally.

Claude Code copies the unusable records into the `.set-aside` file and drops them from the list. Claude Code never reads the copies back, and the copies age out on the [`cleanupPeriodDays`](/docs/en/settings-reference#cleanupperioddays) schedule.

### `does not load (...), so Claude Code ignores the whole file`

The command worked. The settings file the warning names has an error, so Claude Code ignores the whole file, including anything the command wrote there, until you fix it.

Fix the error the warning names. For a value Claude Code doesn't accept, [Fix a broken settings file](/docs/en/settings#fix-a-broken-settings-file) says how. Then run the command again if its change is no longer in the file.

The warning follows the success line of `claude plugin install`, `enable`, `disable`, or `claude plugin marketplace add` in your shell:

```text theme={null}
⚠ /home/user/.claude/settings.json does not load (its "permissions" is not valid), so Claude Code ignores the whole file, including anything this command wrote there. Fix the file, then run this command again if its change is missing. If a newer Claude Code wrote the file, update Claude Code instead.
```

The text in parentheses names the error:

* **`its "<key>" is not valid`**: the quoted setting holds a value Claude Code doesn't accept. Look up the setting in the [settings reference](/docs/en/settings-reference) for the values it takes. When more than one value fails, the text names the first setting and counts the others, as in `its "permissions" and 1 other value are not valid`.
* **`it is not a JSON object`**: the file's top level isn't a JSON object, such as a file whose top level is an array.

### `Disabled in ~/.claude/settings.json but still loads`

You set a plugin to `false` in `~/.claude/settings.json`, and its row in `claude plugin list` or `/plugin` shows this message followed by the source that enables it, such as `— project settings enable it, which overrides your user setting`. A `true` in that higher-precedence source is overriding your user setting.

To opt out of a project-enabled plugin on your machine, set the id to `false` in `.claude/settings.local.json`, which has higher precedence than the project file. For the other sources the message can name, see [Disabled in user settings but still loads](/docs/en/plugins/loading#disabled-in-user-settings-but-still-loads).

### `Plugin "<name>" is on in project settings but isn't installed here`

The **Errors** tab shows this line for a plugin your project's `.claude/settings.json` enables, with the guidance `Run claude plugin install <name>@<marketplace> --scope project to install it for this project`.

A repository's settings can enable a plugin for everyone who opens it, but they don't install it. When the plugin comes from an external source such as a GitHub repository or an npm package, Claude Code doesn't download it until you install it yourself. Run the command from the guidance line in your shell, then reload:

```shell theme={null}
claude plugin install <name>@<marketplace> --scope project
```

After you run `/reload-plugins` in your session, the **Errors** tab entry is gone and the plugin is listed under **Installed**.

If your organization pre-installs plugins for you, it does so through managed settings instead. See [Pre-install and require plugins](/docs/en/plugins/org#pre-install-and-require-plugins).

### A plugin stays installed after `plugin uninstall` on Windows

On Windows, you run `claude plugin uninstall` at project or local scope and it reports success, but `claude plugin list` or `/plugin` still lists the plugin.

`installed_plugins.json` held two install records of the plugin for the project folder, each spelling the folder's path differently, and one uninstall removes one of them. To check, run `claude plugin list --json` in your shell. The plugin's remaining row has a `projectPath` that spells the folder differently from where you ran the uninstall, such as `c:\work\app` for `C:\work\app`.

Run the same uninstall command again, with the same `--scope`, from the same folder. The second run finds no record under its own spelling of the path, so it removes the one under the other spelling. For a project-scope install:

```shell theme={null}
claude plugin uninstall <name>@<marketplace> --scope project
```

Then run `claude plugin list --json` again to confirm that the row is gone.

Before v2.1.295, the second run fails with `Plugin "<name>" is not installed in project scope`. Run `claude update`, then run the uninstall again.

### A plugin installed from a git repository shows version `unknown`

`Version: unknown` in `claude plugin list` can mean Claude Code couldn't read the commit it uses as a git-sourced plugin's version. The plugin may have its own repository or be inside a git-hosted marketplace.

Run these commands in your shell, replacing `formatter@my-marketplace` with the plugin's `name@marketplace` line from `claude plugin list`:

**1. Update Claude Code**

[Update Claude Code](/docs/en/setup#update-claude-code) to v2.1.302 or later, which clones in a format it can read the commit from:

```shell theme={null}
claude update
```

**2. Update the marketplace**

Update Claude Code's copy of the marketplace, which holds the commit for plugins inside the marketplace repository:

```shell theme={null}
claude plugin marketplace update my-marketplace
```

**3. Update the plugin**

Update the plugin to rewrite its recorded version:

```shell theme={null}
claude plugin update formatter@my-marketplace
```

**4. Check the version**

Check the `Version:` line for a value such as a [12-character commit ID](/docs/en/plugins/loading#how-claude-code-computes-the-version):

```shell theme={null}
claude plugin list
```

`claude plugin update` [changes one scope's block per run](/docs/en/plugins/cli-reference#which-scope-the-command-updates). At project or local scope, run it from the folder of each project that uses the plugin.

For a block still showing `unknown`, rerun the update with that block's `Scope:` value:

```shell theme={null}
claude plugin update formatter@my-marketplace --scope project
```

If the block still shows `unknown` after the rerun, see [Get more help](/docs/en/troubleshooting#get-more-help).

### `Couldn't load hooks from <path>` and hooks that don't fire

A plugin's hooks don't run, or one blocks an action. Either the **Errors** tab shows a load failure for them, or the hooks load and you see `<hook name> hook failed` notices or a blocking error in the transcript. A hook can also load without error and not fire.

#### Hooks fail to load

The **Errors** tab or `claude plugin list` shows messages such as these:

* **`Couldn't load hooks from <path>`**, **`Failed to load hooks from <path>`**, or **`Hook load failed`**: fix the named problem, such as invalid JSON or a missing top-level `hooks` key. To catch a JSON syntax problem in `hooks/hooks.json` before you publish the plugin, run `claude plugin validate <plugin-directory>` in your shell
* **`hooks path not found: <path>`** or **`Path not found: <path> (hooks)`**: no file exists at `<path>`. Fix the path or add the file
* **`hooks path escapes plugin directory: <path>`**: see [Path escapes plugin directory](/docs/en/errors#path-escapes-plugin-directory)

#### `hook failed` notices in the transcript

To see what went wrong, read the stderr under a `<hook name> hook failed` notice or after `hook error: Failed with non-blocking status code:`.

The following errors each have their own fix:

* **`/bin/sh: node: command not found`**: install Node.js or add it to the `PATH` of the terminal you start `claude` from
* **The plugin's path cut off at a space**: wrap the `${CLAUDE_PLUGIN_ROOT}` variable in double quotes in the hook's shell-form command, or use [exec form](/docs/en/hooks#exec-form-and-shell-form). To find the unquoted variable, run `claude plugin validate` on the plugin's directory and look for its [quoting warning](/docs/en/plugins/manifest-reference#quoting-and-path-separators)
* **`Failed to run: Plugin directory does not exist: <path>`**: see [`Plugin directory does not exist`](#plugin-directory-does-not-exist)

For any other error, capture the full stderr with [debug logging](/docs/en/hooks#debug-hooks).

#### A plugin hook blocks a tool call or prompt

A hook that exits with code 2 [blocks the action it ran for](/docs/en/hooks#exit-code-2). When a plugin's hook blocks this way and its stderr is the blocking message, the error ends with `This hook comes from the <plugin> plugin.` so that you know which plugin to disable or fix. Before v2.1.281, the error didn't name the plugin.

If that message shows the plugin's path cut off at a space, apply the [unquoted `${CLAUDE_PLUGIN_ROOT}` fix](#hook-error-notices-in-the-transcript).

#### Hook loads but never fires

If a hook loads without error but never fires, first run `/plugin` in your session and open the plugin's details. A note there that begins `Its hooks.json hooks do not run` means another enabled plugin with the same name registered its hooks instead, and [Hooks when two enabled plugins share a name](/docs/en/plugins/loading#hooks-when-two-enabled-plugins-share-a-name) says which copy that is and how to switch. Otherwise, check the hook's definition and then watch it run:

**1. Check the event name**

Event names are case-sensitive, so confirm yours matches exactly, for example `PostToolUse`.

**2. Check the matcher**

For a tool event such as `PostToolUse`, confirm the hook's `matcher` matches the tool name.

**3. Trigger the event on purpose**

Turn on debug logging as [Debug hooks](/docs/en/hooks#debug-hooks) describes. For a `PostToolUse` hook, ask Claude to edit a file.

**4. Read the debug log**

Open the [debug log](/docs/en/hooks#debug-hooks). A hook that ran shows up there with its exit code.

### `Plugin directory does not exist: <path>`

Run `/reload-plugins` at the Claude Code prompt first, even if the message says to reinstall. A plugin's hook fails with `Failed to run: Plugin directory does not exist`, and the hook doesn't run, when the directory your session loaded the plugin's hooks from is gone from disk. [`Plugin directory not found at path: <path>`](#plugin-directory-not-found-at-path) is a different message, about a marketplace entry.

The reload loads the plugin's hooks from its current directory. The failure is shown once per session for each hook event and command, so the hook going quiet doesn't confirm the fix. Read the reload's output instead:

* **`Reloaded:` with no errors line**: the plugin's hooks no longer point at the missing directory
* **`N errors during load. Run /plugin for details.`**: open the **Errors** tab in `/plugin` and follow this page's entry for the message it shows
* **A line that ends `Run /reload-plugins --force to apply.`**: nothing reloaded, and the hooks keep failing. Run `/reload-plugins --force` at the Claude Code prompt

### `Invalid MCP server config for "<server>"` and MCP servers that don't start

A plugin bundles an MCP server, and the **Errors** tab shows `Invalid MCP server config for "<server>": <error>`, or the server is listed but `/mcp` never shows it connected.

#### `Invalid MCP server config for "<server>": <error>`

What you fix depends on the error after the server name, for example:

* **`Missing environment variables: <names>`**: set those variables in the shell you start Claude Code from, then start a new session
* **`URL is unset or invalid`**: a `${user_config.*}` option that the URL uses isn't set. Run `/plugin configure <plugin>` to set it
* **`has an invalid MCP url`** or **`headersHelper for MCP server '<server>' references ${user_config.*}`**: the plugin's own configuration is at fault. Fix the `url` or `headersHelper` in your plugin's MCP configuration, or report it to the plugin's author if the plugin isn't yours. The `headersHelper` case has its own entry under [plugin command references user_config](/docs/en/errors#plugin-command-references-user-config)

#### `Bundled MCP server "<name>" was not started: it needs configuration`

The plugin includes the server as an [MCPB bundle](/docs/en/plugins/components#include-a-packaged-mcpb-server) that declares `user_config`, and a required setting has no saved value yet or a saved value fails the bundle's own validation, so Claude Code skips starting the server. The rest of the plugin works.

For a plugin from a marketplace, select it on `/plugin`'s **Installed** tab and choose **Configure** to supply the values. After you save, `/plugin` closes and Claude Code reloads plugins as described under [Manage installed plugins](/docs/en/plugins/install#manage-installed-plugins). The server starts once that reload applies. Before v2.1.285, Claude Code skipped the server without showing this line.

#### Server is configured but never connects

Run `/mcp` to see the server's status. When the server is healthy, `/mcp` lists it as connected.

To read the error the server printed while starting, run `claude --debug` and open the log at `~/.claude/debug/<session-id>.txt`. The `--debug` flag doesn't print to the terminal.

> [!NOTE]
>
> When a connection to a [plugin's stdio server](/docs/en/mcp#plugin-provided-mcp-servers) failed less than 15 minutes before you ran `claude --debug`, Claude Code [doesn't start the server](/docs/en/errors#skipping-connection-recent-failure-cached). In the new session, select **Reconnect** from the server's menu in `/mcp` to start it, then open the log.

If a server entry in the plugin's `.mcp.json` fails the schema, Claude Code drops that server and records `Invalid MCP server config for <server> in <path>` in the debug log. To find the entry without loading the plugin, run `claude plugin validate` in your shell on the plugin directory, which reports it as an error.

Before v2.1.281, `claude plugin validate` didn't check `.mcp.json`.

#### Server works with `--plugin-dir` but fails after install

You're the plugin's author, and the server starts when you load the plugin from its source directory with `--plugin-dir` but fails once the plugin is installed.

Claude Code copies an installed plugin into its cache, so a path that only works from the source directory breaks. Write paths inside the plugin with `${CLAUDE_PLUGIN_ROOT}`.

For paths that reach outside the plugin directory, see [Files the plugin references outside its directory aren't found](#files-the-plugin-references-outside-its-directory-arent-found).

### Language server doesn't start, uses too much memory, or reports wrong diagnostics

You installed a [code intelligence plugin](/docs/en/plugins/code-intelligence) and Claude isn't seeing diagnostics, or the language server is using too much memory or reporting errors that aren't real.

#### Language server doesn't start

The plugin connects to a language server binary you install separately, and Claude Code spawns it by command name from your `PATH`.

The `/plugin` **Errors** tab shows the failure with its reason, such as `Executable not found in $PATH: "<binary>"`, and `claude --debug` logs it as `LSP server <name> failed to start: <reason>`.

Install the binary and confirm it's on the `PATH` of the terminal you start `claude` from, for example with `which typescript-language-server`. Then start a new session.

#### Language server uses too much memory

Language servers such as `rust-analyzer` and `pyright` index the whole project. Disable the plugin with `/plugin disable <plugin>` in a session and rely on Claude's built-in search tools instead.

#### False positive diagnostics in a monorepo

A language server that isn't configured for the workspace can report unresolved imports for internal packages. There's nothing to fix on the Claude Code side, and the diagnostics don't stop Claude from editing code.

## Build a plugin

You're developing a plugin and loading it with `--plugin-dir` or installing it from a local marketplace. These entries cover the failures you hit while developing a plugin. For the checks to run after each change, see [Test and debug](/docs/en/plugins/create#test-and-debug).

Two failures that also reach a plugin's users have their entries under [Plugin installed but not working](#plugin-installed-but-not-working):

* **A hook that doesn't fire**: see [hooks that don't fire](#failed-to-load-hooks-from-and-hooks-that-dont-fire)
* **An MCP server that doesn't start**: see [MCP servers that don't start](#invalid-mcp-server-config-for-and-mcp-servers-that-dont-start)

### `commands path not found: <path>`

The **Errors** tab shows `commands path not found: <absolute path>` with the guidance `Check that the path in your manifest or marketplace config is correct`. The same message appears for `skills`, `agents`, and `hooks`.

Claude Code resolved a path from your `plugin.json` or marketplace entry against the plugin root and found nothing there. The path in the message is the absolute path it checked, so compare it with what's on disk. Fix the path or create the directory, then run `/reload-plugins`.

> [!NOTE]
>
> Before v2.1.299, this message could appear at startup on a row labeled with a tag such as `synced[0]`. That row is for a plugin [synced from claude.ai](/docs/en/plugins/loading#synced-plugins). It appeared when another Claude Code session on your machine had updated the plugin moments before and moved its files. To load the plugin, restart Claude Code. To keep the message from appearing for this reason, update to v2.1.299 or later.

Paths in the manifest are relative to the plugin root and start with `./`. A path that resolves outside the plugin root is reported as `<component> path escapes plugin directory` instead and is dropped.

### `--plugin-dir` at a marketplace root doesn't load the plugins under `plugins/`

You started `claude --plugin-dir <path>` and see no error, but the plugin's skills, agents, and hooks aren't there.

`--plugin-dir` takes the plugin's root directory, the one that contains `.claude-plugin/plugin.json` and the component directories such as `skills/`. If you point it at a marketplace root instead, Claude Code doesn't read `marketplace.json`, so a plugin under `plugins/` doesn't load, and you see no error. Before v2.1.281, Claude Code loaded a marketplace root as one empty plugin named after that directory. Point the flag at the plugin directory itself:

```shell theme={null}
claude --plugin-dir ./my-marketplace/plugins/my-plugin
```

Then open **Installed** in `/plugin`, where the plugin's details pane lists its components.

### Files the plugin references outside its directory aren't found

A plugin works from its source directory with `--plugin-dir` but fails after install, with errors about a path such as `../shared-utils`.

Claude Code copies an installed plugin into its cache and loads it from there, so a path that reaches outside the plugin's own directory points at nothing in the cache. Move the shared files inside the plugin directory, or reference them through a symlink inside it. For where the cache is and how paths resolve, see [Find plugins on disk](/docs/en/plugins/loading#find-plugins-on-disk).

### `${CLAUDE_PLUGIN_ROOT}` shows forward slashes on Windows

On Windows, a plugin hook that runs through Git Bash receives `${CLAUDE_PLUGIN_ROOT}` as `C:/Users/you/...` rather than `C:\Users\you\...`, and a script that expected backslashes breaks.

With Git Bash installed, a [shell-form hook](/docs/en/hooks#exec-form-and-shell-form) runs through Git Bash by default. For a hook that runs through Git Bash, Claude Code passes the path with forward slashes so that Bash doesn't read backslashes as escapes. Bash builtins, MSYS tools, and native Windows binaries all accept that form.

If your script needs backslashes, switch the hook to one of the forms that keep native paths, described under [exec form and shell form](/docs/en/hooks#exec-form-and-shell-form):

* An exec-form hook, which spawns the process directly with an `args` array
* A hook with `"shell": "powershell"`

### Plugin loads but its skills are missing

Your plugin is listed under **Installed** with no errors, but its skills aren't offered when you type `/`.

Skills load from `skills/` at the plugin root and commands from `commands/` at the plugin root. Only `plugin.json` belongs inside `.claude-plugin/`, and a `skills/` directory inside `.claude-plugin/` isn't scanned. Move the directories to the plugin root and run `/reload-plugins`. Afterward, the plugin's details pane in `/plugin` lists the skills, and typing `/` offers them.

Each skill is a directory containing `SKILL.md`. A `skills` entry in the manifest that points at a `SKILL.md` file rather than its directory is reported as `path is a file; skills entries must be directories containing SKILL.md`.

### Skill loads but Claude never invokes the skill

Your plugin's skill runs when you type its `/<plugin>:<skill>` command, but Claude never invokes it in response to a plain request.

Check these causes in order:

* **The skill sets `disable-model-invocation: true`**: the template skill in [Create your first plugin](/docs/en/plugins/create#create-your-first-plugin) sets it. Remove the line from a skill you want Claude to invoke on its own. [Control who invokes a skill](/docs/en/skills#control-who-invokes-a-skill) covers the field
* **The description doesn't match how people ask**: work through the checks in [Skill not triggering](/docs/en/skills#skill-not-triggering)
* **The description is truncated**: when many skills are installed, Claude Code shortens descriptions to fit the listing's character budget, which can strip the keywords Claude needs to match a request. See [Skill descriptions are cut short](/docs/en/skills#skill-descriptions-are-cut-short)

To measure how often the skill triggers across realistic prompts rather than checking one at a time, write an eval case with a [`tool_used: Skill` grader](/docs/en/plugin-evals#create-your-first-eval-suite) and run it with `claude plugin eval` after each description change.

### `<directory> is not a plugin or skill folder` from `claude plugin eval init`

You ran `claude plugin eval init` from a directory that isn't a plugin's root, such as your home directory or the root of a repository that keeps the plugin in a subdirectory. `init` writes the suite under the working directory, so it stops instead of creating an `evals/` directory the plugin would never see.

Change to the plugin's root, the directory that holds `.claude-plugin/plugin.json` or the skill's `SKILL.md`, and run the command again. To scaffold the suite somewhere else on purpose, pass `--eval-dir`. See [Test plugins with evals](/docs/en/plugin-evals).

### The `userConfig` dialog never appears

Your plugin declares `userConfig` options, but no configuration dialog appears when you install it.

Whether the install asks for the values depends on where you run it:

* **`/plugin install <plugin>` in a session, or the Discover tab in `/plugin`**: the dialog opens when an option marked `required` has no `default` value and isn't set yet
* **The VS Code extension's Manage plugins dialog**: after you install the plugin, a form asks for unset options that are marked `required` and have no `default` value. To set the other options, [open the plugin's options form](/docs/en/plugins/install#configure-a-plugin-in-vs-code). Before v2.1.285, installing there showed no options form, so set the values from a terminal session with `/plugin configure <plugin>@<marketplace>`
* **`claude plugin install` in your shell**: doesn't prompt for `userConfig` values. It saves any `--config KEY=VALUE` values you pass. If options remain unset, it can print `N userConfig options not yet set — run /plugin configure <plugin>@<marketplace> in Claude Code, or pass --config KEY=VALUE.` When any option that line counts is required, `(M required)` follows `not yet set`.

#### Set the `userConfig` values

If you installed from the shell, pass the values with `--config`, one flag per option:

```shell theme={null}
claude plugin install my-plugin@my-marketplace --config api_url=https://example.com
```

When every option is set, the install output carries no `not yet set` line.

To open the dialog afterwards instead, run `/plugin configure my-plugin@my-marketplace` in a session. From the shell, [`claude plugin configure`](/docs/en/plugins/cli-reference#plugin-configure) shows which options are still unset and saves values piped in on stdin. It requires Claude Code v2.1.285 or later.

If you pass a `--config` key the manifest doesn't declare, the plugin still installs, and the command prints `⚠ Installed, but --config not applied: --config key "<key>" isn't declared in this plugin's userConfig.` followed by the keys the plugin does declare.

For a plugin that ships an [MCPB bundle file](/docs/en/plugins/components#include-a-packaged-mcpb-server) declaring `user_config` of its own, the message reads `isn't declared in this plugin's userConfig or by its bundled MCP servers.` instead, and the known keys include that server's keys, written `<server>.<key>`. A bundle the manifest references by URL isn't read at install time, so its keys aren't listed and the message says to configure it in `/plugin`. Setting `<server>.<key>` keys requires Claude Code v2.1.285 or later.

### `claude plugin validate` reports errors

You ran `claude plugin validate <path>`, or `/plugin validate <path>` in a session, and it printed `Found N errors` and `Validation failed`, then exited with code 1.

The validator reads the manifest at the path you give it: `.claude-plugin/plugin.json` for a plugin directory, `.claude-plugin/marketplace.json` for a marketplace directory, or both for a directory that holds both. For a marketplace, it prefixes problems in an entry's own manifest with the entry index, as `plugins[1] plugin.json → json: ...`. Before v2.1.289, Claude Code validated a directory that holds both as a marketplace alone.

This table lists some of the messages `claude plugin validate` prints, including `No frontmatter block found` and `Unknown field '<key>'`, two warnings that fail validation only with `--strict`:

| Message | Cause | Fix |
| :- | :- | :- |
| `File not found: <path>` | The path has no manifest, or doesn't exist. | Run the command against the plugin or marketplace root, the directory that contains `.claude-plugin/`. |
| `No manifest found in directory. Expected .claude-plugin/marketplace.json or .claude-plugin/plugin.json` | The directory has no `.claude-plugin/` manifest. | Create the manifest, or point at the right directory. |
| `Invalid JSON syntax: <parse error>` | The manifest, or `hooks/hooks.json`, isn't valid JSON. | Fix the JSON. Until you fix `hooks/hooks.json`, a session loads the plugin without the hooks in that file. |
| `Path not found: <path>. The runtime loader will report this as a load failure.` | A component path in the manifest doesn't exist. | Fix the path or create the directory. |
| `Path contains ".." which could be a path traversal attempt: <path>` | A component path escapes the plugin directory. | Use paths inside the plugin root. |
| `Path is a file; skills entries must be directories containing SKILL.md` | A `skills` entry points at `SKILL.md` instead of its directory. | Point at the parent directory, or `.` for a root-level `SKILL.md`. |
| `differ only by letter case or Unicode form` or `Windows can open this path as another file` | The path can open a different file depending on the operating system. | Change the name or path as the message says. |
| `No frontmatter block found` or `YAML frontmatter failed to parse: <error>` | A skill, agent, or command file has missing or invalid YAML frontmatter. | Add or fix the frontmatter between `---` delimiters. Reported when validating a plugin directory. |
| `Plugin name "<name>" is reserved: it passes as one of Anthropic's own` | The plugin's `name` is one of the [reserved names](/docs/en/plugins/manifest-reference#name). | Rename the plugin for what it does. |
| `Must be a version range such as ">=2.1.0"; got "<value>". It will be ignored at load time.` | Claude Code can't read the `claude-code` value under `engines` as a semver range. | Set the value to a range of Claude Code versions, such as `">=2.1.0"`. See the [`engines` field](/docs/en/plugins/manifest-reference#fields). |
| `Unknown field '<key>'` | The manifest has a field the schema doesn't define. | Remove it, or use the name the message suggests. Claude Code ignores unknown fields at load time. For `privacyPolicyUrl` and the other directory listing fields in `plugin.json`, see [Directory listing fields](/docs/en/plugins/manifest-reference#directory-listing-fields). |

Run the command again after each fix until it prints no errors.

`plugin.json` fields are on the [manifest reference](/docs/en/plugins/manifest-reference), and marketplace-level messages are under [Marketplace validation errors](#marketplace-validation-errors).

### `Plugin <name> has conflicting manifests`

The plugin fails to load with `Plugin <name> has conflicting manifests: both plugin.json and marketplace entry specify components.`

The plugin has its own `plugin.json`, and its marketplace entry sets `strict: false` while also declaring any of `commands`, `agents`, `skills`, `hooks`, `outputStyles`, or `themes`. Remove those fields from the entry, or set `strict: true` in the entry so Claude Code appends them to `plugin.json`. See [Strict mode](/docs/en/plugins/marketplace-reference#strict-mode).

### `Warning: No commands found in plugin <name> custom directory`

When the plugin loads, the `claude --debug` log at `~/.claude/debug/<session-id>.txt` records `Warning: No commands found in plugin <name> custom directory: <path>. Expected .md files or SKILL.md in subdirectories.` Nothing appears in the session or the **Errors** tab.

The `commands` path in the manifest exists but holds no `.md` files and no `SKILL.md` in a subdirectory. Add the command files, or remove the path from the manifest.

## Host a marketplace

You publish a marketplace and a user reports an error, or your own validation fails. These entries are for the marketplace owner.

### Plugins with relative paths fail in URL-based marketplaces

Users added your marketplace with an `https://example.com/marketplace.json` URL. Installs of plugins whose `source` is a relative path, such as `./plugins/my-plugin`, fail with `its marketplace entry path does not stay inside the marketplace directory`. Already-installed plugins fail to load with `Plugin source path refused`. Both messages have an [error reference entry](/docs/en/errors#marketplace-entry-path-does-not-stay-inside-the-marketplace-directory).

When a user adds a URL-based marketplace, Claude Code downloads only the `marketplace.json` file itself. It doesn't fetch plugin files by relative path from that server, so a relative path in an entry points at a directory that was never fetched. Give each entry a source Claude Code can fetch on its own, such as a GitHub repository:

```json theme={null}
{ "name": "my-plugin", "source": { "source": "github", "repo": "owner/repo" } }
```

Alternatively, host the marketplace in a git repository and tell users to add it with the repository URL. For a git source, Claude Code clones the whole repository, so relative paths resolve. Source types are on the [marketplace reference](/docs/en/plugins/marketplace-reference).

### A root plugin's files from a git submodule are missing after install

Your plugin is at the marketplace root and runs or reads a file from a git submodule of the repository. After install, the submodule's directory is empty. Before v2.1.295, Claude Code fetched every submodule, so the directory was populated.

When Claude Code clones your marketplace, it fetches only the [submodules that hold plugin files](/docs/en/plugins/marketplace-reference#git-submodules-in-the-marketplace-repository). For a plugin at the root, it decides by reading the paths in the plugin's configuration and the text of the plugin's files. It can't see a path that a script builds while it runs.

Write a path into the submodule out in full where Claude Code can read it, such as `${CLAUDE_PLUGIN_ROOT}/vendor/tool/run.sh` in a hook command. Claude Code then fetches every submodule in the repository for that plugin.

### Marketplace validation errors

You ran `claude plugin validate .` from your marketplace directory and it reported errors or warnings on the marketplace file itself.

`claude plugin validate` also validates each entry whose `source` is a local path and warns when the entry's `version` disagrees with the plugin's own manifest.

The table lists the marketplace-level messages. Entry-level messages are the plugin messages under [`claude plugin validate` reports errors](#claude-plugin-validate-reports-errors), prefixed with `plugins[N] plugin.json →`.

| Message | Kind | Fix |
| :- | :- | :- |
| `Duplicate plugin name "<name>" found in marketplace` | Error | Give each plugin a unique `name`. |
| `Path contains "..": <path>` under `plugins[N].source` | Error | Use paths relative to the marketplace root without `..` segments. |
| `Marketplace name cannot contain control or bidirectional-formatting characters` | Error | Remove the character from the name, such as an escape or a newline. |
| `Plugin name cannot contain control or bidirectional-formatting characters` | Error | Remove the character from the plugin `name`. |
| `Claude Code cannot install plugins from marketplace "<name>". Each part of a plugin id (plugin@marketplace) may use only the letters a-z and A-Z, digits, ".", "_" and "-", and must start with a letter or digit. Change the marketplace's "name".` | Error | Rename the marketplace to fit the rule the message states. |
| `Claude Code cannot install plugin "<name>". Each part of a plugin id (plugin@marketplace) may use only the letters a-z and A-Z, digits, ".", "_" and "-", and must start with a letter or digit. Change this entry's "name".` | Error | Rename the entry to fit the rule the message states. |
| `Marketplace has no plugins defined` | Warning | Add at least one entry to `plugins`. |
| `No marketplace description provided` | Warning | Add a top-level `description`. |
| `Plugin name "<name>" is not kebab-case` under `plugins[N] plugin.json → name` | Warning | Rename to lowercase letters, digits, and hyphens; the claude.ai marketplace sync requires that form. |
| `Entry declares version "<a>" but <path>/plugin.json says "<b>"` | Warning | Update the entry to match `plugin.json`, which is authoritative at install time. |
| `Marketplace name "<name>" is reserved in Claude Desktop` | Warning | Rename the marketplace. Claude Desktop's managed marketplace sync rejects `org`, `org-provisioned`, and `unknown` in any casing. |
| `Marketplace name "<name>" is not accepted by Claude Desktop` or `Plugin name "<name>" is not accepted by Claude Desktop` | Warning | Rename to at most 128 characters of letters, digits, `.`, `_`, and `-`, starting with a letter or digit. |

Before v2.1.247, a marketplace name containing control or bidirectional-formatting characters was reported only as `Marketplace name impersonates an official Anthropic/Claude marketplace`.

## Blocked by your organization

Your organization deploys managed settings that restrict plugins, and a command was refused with a policy message. These entries name the setting behind each refusal so you know what to ask your administrator for. For the admin side, see [Manage plugins for your organization](/docs/en/plugins/org).

### `Marketplace source '<source>' is blocked by enterprise policy`

You ran `/plugin marketplace add`, `update`, or an install, and Claude Code refused with this line.

Your administrator set `blockedMarketplaces` or `strictKnownMarketplaces` in managed settings, and this source isn't permitted. Ask your administrator to allow the source, or add one of the allowed sources the message lists.

Match the rest of the message to see what kind of policy blocked the source:

* **`Allowed sources: <list>`**: the block comes from the `strictKnownMarketplaces` allowlist rather than the `blockedMarketplaces` blocklist
* **`No external marketplaces are allowed.`**: the `strictKnownMarketplaces` allowlist is empty
* **A `Tip:` that the shorthand assumes github.com**: the allowlist permits a git host by hostname, and the `owner/repo` shorthand you passed points at github.com. If the repository lives on your internal host, add it again with its full URL, such as `git@git.example.com:owner/repo.git`

A marketplace you added before the policy became more restrictive stops refreshing too, because the policy applies on every refresh.

### `Marketplace "<name>" is not in the allowed marketplace list`

The **Errors** tab shows this line, or `Marketplace "<name>" is blocked by enterprise policy`, for a marketplace you already have registered.

The same managed settings that block a [marketplace source](#marketplace-source-is-blocked-by-enterprise-policy) apply at load time. `strictKnownMarketplaces` doesn't include this marketplace, or `blockedMarketplaces` names it, so Claude Code didn't load one or more of its plugins. For the allowlist variant, the guidance line shows the allowed sources, or `Contact your administrator to configure allowed marketplace sources`. For the blocklist variant it reads `This marketplace source is explicitly blocked by your administrator`.

### `Plugin "<name>" is blocked by your organization's policy and cannot be installed`

An install was refused with this line, an enable with the same line ending `cannot be enabled`, or an install or update with one naming the reason: `Plugin "<name>" is from marketplace "<marketplace>", which is blocked by your organization's policy`, or `Plugin "<name>" depends on "<dep>", which is blocked by your organization's policy`.

Managed settings block this plugin, its marketplace, or a dependency it needs. Ask your administrator which entry applies.

When you install from `/plugin`, ask your administrator about other forms of the message too, such as:

* `Plugin "<name>" is blocked by your organization's policy and can't be installed`
* `Can't install "<name>": dependency "<dep>" is blocked by your organization's policy`

### `--plugin-dir is disabled by your organization's managed settings (disableSideloadFlags)`

You started `claude` with `--plugin-dir`, `--plugin-url`, `--agents`, or `--mcp-config`. Claude Code exited with this message and `Plugins, custom agents, and MCP servers can only be loaded from sources your administrator has approved.`

Your administrator set `disableSideloadFlags` in managed settings, which turns off the flags that load plugins, agents, and servers from arbitrary paths. Load the plugin from an approved marketplace instead, or ask your administrator to remove the setting. If you see the message in Xcode, for either `--mcp-config` or `--plugin-dir`, ask your administrator to [allow Xcode's MCP server](/docs/en/settings-reference#allowedmcpconfigflagservers).

A related message in the `/plugin` **Errors** tab is `--plugin-dir copy of "<name>" ignored: plugin is locked by managed settings`. Managed settings enable or disable that plugin by name, and Claude Code ignores your `--plugin-dir` copy of it so the flag can't override the policy.

### `Plugins from ~/.claude/skills/ are blocked by your organization's managed settings`

You ran `claude plugin init` or `claude plugin enable`, and it stopped with this line. The message names `strictKnownMarketplaces or blockedMarketplaces` and asks your administrator to add `{"source":"skills-dir"}` to `strictKnownMarketplaces` or remove it from `blockedMarketplaces`.

The `skills-dir` source stands for plugins Claude Code loads from your `~/.claude/skills/` directory. Ask your administrator to make the change the message names.

### `Command-sourced plugins are disabled by your organization's managed settings`

You installed or updated a plugin with a `command` source, and it stopped with this line and `The plugin was not installed or updated and its command was not run.`

Your administrator set `disableCommandPluginSources`, so Claude Code refuses to run the marketplace-declared command that produces the plugin. Setting `allowManagedHooksOnly` alone has the same effect when `disableCommandPluginSources` is unset. Ask your administrator whether the plugin can be published from a source type the policy allows.

### `Marketplace '<name>' is seed-managed`

You ran `claude plugin marketplace update <name>`, and it failed with `Marketplace '<name>' is seed-managed (<dir>)` and a hint to ask your admin.

An operator pre-populated this marketplace through `CLAUDE_CODE_PLUGIN_SEED_DIR`, and Claude Code treats a seed-managed marketplace as read-only. A bulk `marketplace update` skips it and updates the others.

To change the marketplace's content, ask the person who maintains the seed image to update it. For the procedure, see [Seed containers and CI](/docs/en/plugins/org#seed-containers-and-ci).

## Next steps

* [Plugin loading reference](/docs/en/plugins/loading): why scopes, the cache, and precedence behave the way they do
* [Plugin commands reference](/docs/en/plugins/cli-reference): flags, defaults, output, and exit codes for the `claude plugin` commands
* [Install and manage plugins](/docs/en/plugins/install): the install steps from the start
* [Manage plugins for your organization](/docs/en/plugins/org#troubleshoot-policy): policy-side troubleshooting for administrators